---
title: Refusals and fallback pricing
url: https://platform.claude.com/docs/en/build-with-claude/refusals-and-fallback/pricing
description: Which refusals are billed, and what a retry on another model adds.
featureMetadata:
  supportedModels:
    - claude-fable-5-2
    - claude-mythos-5-2
    - claude-fable-5-1
    - claude-mythos-5-1
    - claude-fable-5
    - claude-mythos-5
    - claude-opus-5-6
    - claude-opus-5-5
    - claude-opus-5
    - claude-sonnet-5-6
    - claude-sonnet-5-5
    - claude-haiku-5-5
  supportedPlatforms:
    Claude API: stable
    Amazon Bedrock: stable
    Amazon Bedrock (bedrock-runtime): stable
    Claude Platform on AWS: stable
    Claude Models on Google Cloud (Anthropic managed): stable
    Claude Models on Google Cloud (Google managed): stable
    Microsoft Foundry: stable
---

## Rates

Refusals and fallback have no charge of their own. A billed refusal costs what any other request costs, at the [model prices](https://platform.claude.com/docs/en/about-claude/pricing#model-pricing) of the model that ran it. These rules apply on every platform.

| Refusal | Billed |
| ----- | ----- |
| Partway through the response, in any category | Yes: the input, and the output up to the refusal |
| Before any output, in `bio`, `frontier_llm`, or `reasoning_extraction` | Yes |
| Before any output, in `cyber`, `cryptanalysis`, or `general_harms` | No |
| Before any output, with a `null` category | No |

The billed categories can change. [Refusal categories](https://platform.claude.com/docs/en/build-with-claude/refusals-and-fallback/reference/categories) describes each one.

## How usage is counted

A refusal reports its tokens in `usage` whether or not it’s billed, and no field says which applies. Work it out from `stop_details.category` and from whether the model produced output.

A retry on another model is a separate charge, at that model’s prices. It’s added to any charge for the refusal. Prompt caches belong to one model, so the retry writes the conversation to the fallback model’s cache. [Fallback credit](https://platform.claude.com/docs/en/build-with-claude/fallback-credit) bills the part that was already cached at the read price instead. [Server-side fallback pricing](https://platform.claude.com/docs/en/build-with-claude/refusals-and-fallback/server-side-fallback/pricing) shows how one response reports each attempt.

## Worked example

Suppose Claude Opus 5.5 declines a request of 20,000 uncached input tokens, and Claude Opus 4.8 then answers it in 1,000 tokens. Assume that the input comes to the same count on both models. Prices are in USD.

| Charge | Before any output, not billed | Before any output, billed |
| ----- | ----- | ----- |
| Refusal: 20,000 input tokens at $4 per million | $0 | $0.08 |
| Retry: 20,000 input tokens at $5 per million | $0.10 | $0.10 |
| Retry: 1,000 output tokens at $25 per million | $0.025 | $0.025 |
| Total | $0.125 | $0.205 |

## Controlling spend

* **Stay on the fallback model:** After a fallback, send the conversation’s later turns to the model that answered. That saves an attempt that’s likely to be declined again, and you give up the first model for those turns.
* **Redeem fallback credit:** When you write the retry, send the token from the refusal. Server-side and client-side fallback apply the credit for you.
* **Fix prompts that ask for reasoning:** A `reasoning_extraction` refusal is billed each time, and another model isn’t the fix. [Reasoning extraction](https://platform.claude.com/docs/en/build-with-claude/refusals-and-fallback/reference/categories#reasoning-extraction) lists what to ask for instead.

## More on refusals and fallback

<CardGroup cols={2}>
  <Card title="Refusals and fallback" icon="shield" href="https://platform.claude.com/docs/en/build-with-claude/refusals-and-fallback">
    What a declined request looks like, and how to get an answer from another model.
  </Card>

  <Card title="Refusals and fallback troubleshooting" icon="tool" href="https://platform.claude.com/docs/en/build-with-claude/refusals-and-fallback/troubleshooting">
    Fixes for empty responses, repeated refusals, and refusals that no fallback retried.
  </Card>
</CardGroup>

## Reference

<CardGroup cols={2}>
  <Card title="Refusal responses" icon="file" href="https://platform.claude.com/docs/en/build-with-claude/refusals-and-fallback/reference/responses">
    The fields of a refusal, when it arrives, and how it shows in batches, threads, compaction, and Managed Agents.
  </Card>

  <Card title="Refusal categories" icon="file" href="https://platform.claude.com/docs/en/build-with-claude/refusals-and-fallback/reference/categories">
    What each value of the refusal category covers, which models return it, and how to handle it.
  </Card>

  <Card title="Fallback models" icon="file" href="https://platform.claude.com/docs/en/build-with-claude/refusals-and-fallback/reference/fallback-models">
    Which models can take over a refused request, and what to change in the request when they do.
  </Card>

  <Card title="Fallback with fast mode" icon="file" href="https://platform.claude.com/docs/en/build-with-claude/refusals-and-fallback/reference/fast-mode">
    Which speed a fallback attempt runs at, and what to set for each way of falling back.
  </Card>
</CardGroup>

## Examples

<CardGroup cols={2}>
  <Card title="Retrying a refused request on another model" icon="arrows-clockwise" href="https://platform.claude.com/docs/en/build-with-claude/refusals-and-fallback/examples/retrying-a-refused-request-on-another-model">
    Detect a refusal in your own code, send the request to a second model, and keep the conversation there.
  </Card>
</CardGroup>