---
title: Refusals and fallback troubleshooting
url: https://platform.claude.com/docs/en/build-with-claude/refusals-and-fallback/troubleshooting
description: Fixes for empty responses, repeated refusals, and refusals that no fallback retried.
featureMetadata:
  supportedModels:
    - claude-fable-5-2
    - claude-mythos-5-2
    - claude-fable-5-1
    - claude-mythos-5-1
    - claude-fable-5
    - claude-mythos-5
    - claude-opus-5-6
    - claude-opus-5-5
    - claude-opus-5
    - claude-sonnet-5-6
    - claude-sonnet-5-5
    - claude-haiku-5-5
  supportedPlatforms:
    Claude API: stable
    Amazon Bedrock: stable
    Amazon Bedrock (bedrock-runtime): stable
    Claude Platform on AWS: stable
    Claude Models on Google Cloud (Anthropic managed): stable
    Claude Models on Google Cloud (Google managed): stable
    Microsoft Foundry: stable
---

## The response is empty, and no error was raised

Check `stop_reason` for `refusal` before you read `content`. A refusal is a 200 response, and one that comes before any output has an empty `content` array.

## A benign request was declined

Retry it on another model, with [server-side fallback](https://platform.claude.com/docs/en/build-with-claude/refusals-and-fallback/server-side-fallback), [client-side fallback](https://platform.claude.com/docs/en/build-with-claude/refusals-and-fallback/client-side-fallback), or your own code, as in [Retrying a refused request on another model](https://platform.claude.com/docs/en/build-with-claude/refusals-and-fallback/examples/retrying-a-refused-request-on-another-model). Benign work in security, life sciences, machine learning, and math can fall under one of the [refusal categories](https://platform.claude.com/docs/en/build-with-claude/refusals-and-fallback/reference/categories). If that blocks your organization’s work, [Security and life sciences work](https://platform.claude.com/docs/en/build-with-claude/refusals-and-fallback/reference/categories#security-and-life-sciences-work) links the programs to apply to. For math, see [Math research refusals](https://platform.claude.com/docs/en/build-with-claude/refusals-and-fallback/reference/categories#math-research-refusals).

## Every later turn of the conversation is declined

Remove the turn that was declined, rephrase it, or continue on the model that answered the retry. A conversation that still holds the declined turn keeps getting refusals from the same model. In a message thread, start another thread, as [Message threads](https://platform.claude.com/docs/en/build-with-claude/message-threads#after-a-refusal) describes.

## Requests are declined with `reasoning_extraction`

Remove instructions that ask Claude to put its reasoning in the response, then read [thinking](https://platform.claude.com/docs/en/build-with-claude/thinking) summaries instead. Check system prompts, Skills, tool descriptions, output schemas, and examples. [Reasoning extraction](https://platform.claude.com/docs/en/build-with-claude/refusals-and-fallback/reference/categories#reasoning-extraction) lists the wording that leads to this category.

## `category` and `explanation` are `null`

Branch on `stop_reason` and show a message of your own. A refusal that maps to no named category has `null` in both fields, and that doesn’t change on a retry.

## Fallback is set up, and a refusal still came back

Find the cause in the response, then retry on another model yourself if the category allows it. The likely causes, most common first:

* **Every model declined:** The response is the last model’s refusal, and `model` names it.
* **Server-side fallback excludes the category:** [Refusal categories](https://platform.claude.com/docs/en/build-with-claude/refusals-and-fallback/reference/categories#handling-by-category) says which ones it never retries and what to do instead.
* **Default routing has no model:** With server-side fallback set to `"default"`, some categories have no recommended model. [Server-side fallback troubleshooting](https://platform.claude.com/docs/en/build-with-claude/refusals-and-fallback/server-side-fallback/troubleshooting#the-response-is-still-a-refusal) has the next step.
* **The fallback model couldn’t run:** `stop_details.recommended_model` names a model when it was rate limited or overloaded. [When no fallback runs](https://platform.claude.com/docs/en/build-with-claude/refusals-and-fallback/server-side-fallback/responses#when-no-fallback-runs) lists the other cases.
* **The request skipped the fallback:** A retry handler, a background worker, or a subagent sent it without fallback. The client-side middleware handles only calls to the beta Messages methods.

## Batch results show no errors, and some have no answer

Check `stop_reason` on each succeeded result. A refused batch request has the result type `succeeded`. [Retrying refused batch requests](https://platform.claude.com/docs/en/build-with-claude/refusals-and-fallback/examples/retrying-refused-batch-requests) shows how to collect and resend them.

## Debugging tips

* **Log the category:** Record `stop_details.category` (java, php: `stopDetails.category`; csharp, go: `StopDetails.Category`) and `model` for each refusal, to see which prompts and models produce them.
* **Read traces:** With [API tracing](https://platform.claude.com/docs/en/manage-claude/opentelemetry/api), a request’s span has the refusal category and the model that served the request.
* **Ask for help:** If a reworded request is still declined, [contact support](https://support.claude.com/en/articles/9015913-how-to-get-support) and include the [request ID](https://platform.claude.com/docs/en/api/errors#request-id).

## More on refusals and fallback

<CardGroup cols={2}>
  <Card title="Refusals and fallback" icon="shield" href="https://platform.claude.com/docs/en/build-with-claude/refusals-and-fallback">
    What a declined request looks like, and how to get an answer from another model.
  </Card>

  <Card title="Refusals and fallback pricing" icon="coins" href="https://platform.claude.com/docs/en/build-with-claude/refusals-and-fallback/pricing">
    Which refusals are billed, and what a retry on another model adds.
  </Card>
</CardGroup>

## Reference

<CardGroup cols={2}>
  <Card title="Refusal responses" icon="file" href="https://platform.claude.com/docs/en/build-with-claude/refusals-and-fallback/reference/responses">
    The fields of a refusal, when it arrives, and how it shows in batches, threads, compaction, and Managed Agents.
  </Card>

  <Card title="Refusal categories" icon="file" href="https://platform.claude.com/docs/en/build-with-claude/refusals-and-fallback/reference/categories">
    What each value of the refusal category covers, which models return it, and how to handle it.
  </Card>

  <Card title="Fallback models" icon="file" href="https://platform.claude.com/docs/en/build-with-claude/refusals-and-fallback/reference/fallback-models">
    Which models can take over a refused request, and what to change in the request when they do.
  </Card>

  <Card title="Fallback with fast mode" icon="file" href="https://platform.claude.com/docs/en/build-with-claude/refusals-and-fallback/reference/fast-mode">
    Which speed a fallback attempt runs at, and what to set for each way of falling back.
  </Card>
</CardGroup>

## Examples

<CardGroup cols={2}>
  <Card title="Retrying a refused request on another model" icon="arrows-clockwise" href="https://platform.claude.com/docs/en/build-with-claude/refusals-and-fallback/examples/retrying-a-refused-request-on-another-model">
    Detect a refusal in your own code, send the request to a second model, and keep the conversation there.
  </Card>
</CardGroup>