---
title: Server-side fallback
url: https://platform.claude.com/docs/en/build-with-claude/refusals-and-fallback/server-side-fallback
description: Have the API retry a refused request on another model and return one response.
featureMetadata:
  status: beta
  betaHeader: server-side-fallback-2026-07-01
  supportedModels:
    - claude-fable-5-2
    - claude-mythos-5-2
    - claude-fable-5-1
    - claude-mythos-5-1
    - claude-fable-5
    - claude-opus-5-6
    - claude-opus-5-5
    - claude-opus-5
    - claude-sonnet-5-6
    - claude-sonnet-5-5
  supportedPlatforms:
    Claude API: beta
    Claude Models on Google Cloud (Anthropic managed): beta
---

> **Server-side fallback is in beta:** Send the `server-side-fallback-2026-07-01` beta with each request.

Let Claude Code add this to your project

```text
/claude-api add server-side fallback to this project, as https://platform.claude.com/docs/en/build-with-claude/refusals-and-fallback/server-side-fallback describes
```

Server-side fallback retries a refused request on another model, inside the same API call. Your user gets an answer in one round trip, and your code has no retry to write. The response names the model that answered.

## When to use server-side fallback

Use server-side fallback when you:

* Want an answer from one request, even when the first model declines
* Don’t want to keep a list of fallback models up to date
* Have tested a specific model and want it to take over
* Call the API over HTTP or from a language with no SDK

Use [client-side fallback](https://platform.claude.com/docs/en/build-with-claude/refusals-and-fallback/client-side-fallback) when you want the SDK to retry or when [Availability](https://platform.claude.com/docs/en/build-with-claude/refusals-and-fallback/server-side-fallback#feature-availability) doesn’t list your model or platform. When the choice of model depends on your app’s logic, follow [Retrying a refused request on another model](https://platform.claude.com/docs/en/build-with-claude/refusals-and-fallback/examples/retrying-a-refused-request-on-another-model).

Server-side fallback is available only on the Messages API. With Managed Agents, handle the refused turn as [Refusals and fallback](https://platform.claude.com/docs/en/build-with-claude/refusals-and-fallback#managed-agents) describes.

## What server-side fallback does

When a safety classifier declines the request, the API runs it again on a fallback model, unless the [refusal’s category is excluded](https://platform.claude.com/docs/en/build-with-claude/refusals-and-fallback/reference/categories#handling-by-category). A rate limit, an overload, or a server error on the first model comes back as usual, with no fallback.

![Sequence diagram: the requested model declines, and the API sends the same request to a fallback model](https://platform.claude.com/docs/images/server-side-fallback-sequence.svg)

Three participants side by side: your app, the requested model, and the fallback model, with time running down. Your app sends a request with the fallbacks field to the requested model. The requested model declines. The API sends the same request to the fallback model. The fallback model returns the answer to your app, with a fallback\_message entry. Or, if the fallback model also declines, your app gets the last refusal.

For about 1 hour, later requests in that conversation can go straight to the fallback model. This [sticky routing](https://platform.claude.com/docs/en/build-with-claude/refusals-and-fallback/server-side-fallback/responses#sticky-routing) skips an attempt that’s likely to be declined.

See [Availability](https://platform.claude.com/docs/en/build-with-claude/refusals-and-fallback/server-side-fallback#feature-availability) for the supported models.

## Basic usage

Set `fallbacks` to `"default"` to retry on the model that Anthropic recommends for the refusal’s category. A category with no recommended model stays refused.

<CodeGroup>
  ```bash cURL
  curl https://api.anthropic.com/v1/messages \
    -H "Authorization: Bearer $(ant auth print-credentials --access-token)" \
    -H "anthropic-version: 2026-10-21" \
    -H "anthropic-beta: server-side-fallback-2026-07-01" \
    -H "content-type: application/json" \
    -d '{
      "model": "claude-opus-5-6",
      "max_tokens": 1024,
      "fallbacks": "default",
      "messages": [
        {"role": "user", "content": "How do I prevent buffer overflows in C?"}
      ]
    }'
  ```

  ```bash CLI
  ant beta:messages create \
    --beta server-side-fallback-2026-07-01 \
    --model claude-opus-5-6 \
    --max-tokens 1024 \
    --fallbacks default \
    --message '{role: user, content: "How do I prevent buffer overflows in C?"}'
  ```

  ```python Python
  client = anthropic.Anthropic()

  response = client.beta.messages.create(
      model="claude-opus-5-6",
      max_tokens=1024,
      fallbacks="default",
      messages=[
          {
              "role": "user",
              "content": "How do I prevent buffer overflows in C?",
          }
      ],
      betas=["server-side-fallback-2026-07-01"],
  )
  print(response.model)
  ```

  ```typescript TypeScript
  const client = new Anthropic();

  const response = await client.beta.messages.create({
    model: "claude-opus-5-6",
    max_tokens: 1024,
    fallbacks: "default",
    messages: [{ role: "user", content: "How do I prevent buffer overflows in C?" }],
    betas: ["server-side-fallback-2026-07-01"]
  });
  console.log(response.model);
  ```

  ```csharp C#
  AnthropicClient client = new();

  var response = await client.Beta.Messages.Create(
      new()
      {
          Model = Model.ClaudeOpus5_6,
          MaxTokens = 1024,
          Fallbacks = new Default(),
          Messages =
          [
              new BetaUserMessageParam
              {
                  Content = "How do I prevent buffer overflows in C?",
              },
          ],
          Betas = [AnthropicBeta.ServerSideFallback2026_07_01],
      }
  );
  Console.WriteLine(response.Model.Raw());
  ```

  ```go Go
  client := anthropic.NewClient()
  ctx := context.Background()

  params := anthropic.BetaMessageNewParams{
  	Model:     anthropic.ModelClaudeOpus5_6,
  	MaxTokens: 1024,
  	Fallbacks: anthropic.BetaFallbacksParamOfDefault(),
  	Messages: []anthropic.BetaMessageParam{
  		anthropic.NewBetaUserMessage(
  			anthropic.NewBetaTextBlock(
  				"How do I prevent buffer overflows in C?",
  			),
  		),
  	},
  	Betas: []anthropic.AnthropicBeta{
  		anthropic.AnthropicBetaServerSideFallback2026_07_01,
  	},
  }
  response, err := client.Beta.Messages.New(ctx, params)
  if err != nil {
  	log.Fatal(err)
  }
  fmt.Println(response.Model)
  ```

  ```java Java
  AnthropicClient client = AnthropicOkHttpClient.fromEnv();

  BetaMessage response = client.beta().messages().create(
      MessageCreateParams.builder()
          .model(Model.CLAUDE_OPUS_5_6)
          .maxTokens(1024)
          .fallbacksDefault()
          .addUserMessage("How do I prevent buffer overflows in C?")
          .addBeta(AnthropicBeta.SERVER_SIDE_FALLBACK_2026_07_01)
          .build());
  IO.println(response.model().asString());
  ```

  ```php PHP
  $client = new Client();

  $response = $client->beta->messages->create(
      model: Model::CLAUDE_OPUS_5_6,
      maxTokens: 1024,
      fallbacks: 'default',
      messages: [
          [
              'role' => 'user',
              'content' => 'How do I prevent buffer overflows in C?',
          ],
      ],
      betas: [AnthropicBeta::SERVER_SIDE_FALLBACK_2026_07_01],
  );
  echo $response->model, PHP_EOL;
  ```

  ```ruby Ruby
  client = Anthropic::Client.new

  response = client.beta.messages.create(
    model: Anthropic::Model::CLAUDE_OPUS_5_6,
    max_tokens: 1024,
    fallbacks: :default,
    messages: [
      {role: "user", content: "How do I prevent buffer overflows in C?"}
    ],
    betas: [Anthropic::AnthropicBeta::SERVER_SIDE_FALLBACK_2026_07_01]
  )
  puts response.model
  ```

  ```rust Rust
  let client = Client::from_env()?;

  let question = BetaMessageParam::user("How do I prevent buffer overflows in C?");
  let params = MessageCreateParams::builder()
      .model(Model::ClaudeOpus5_6)
      .max_tokens(1024)
      .messages([question])
      .fallbacks(BetaFallbacksParam::Default)
      .add_beta(AnthropicBeta::ServerSideFallback2026_07_01)
      .build();
  let response = client.beta().messages().create(params).await?;
  println!("{}", response.model);
  ```
</CodeGroup>

## Name your own fallback models

List up to three models, and the API runs them in order until one answers. Each must be one of the requested model’s [permitted fallback models](https://platform.claude.com/docs/en/build-with-claude/refusals-and-fallback/reference/fallback-models#permitted-fallback-models). An entry can also change the [settings for each attempt](https://platform.claude.com/docs/en/build-with-claude/refusals-and-fallback/server-side-fallback/requests#settings-for-each-attempt), such as `max_tokens`.

<CodeGroup>
  ```bash cURL
  curl https://api.anthropic.com/v1/messages \
    -H "Authorization: Bearer $(ant auth print-credentials --access-token)" \
    -H "anthropic-version: 2026-10-21" \
    -H "anthropic-beta: server-side-fallback-2026-07-01" \
    -H "content-type: application/json" \
    -d '{
      "model": "claude-opus-5-5",
      "max_tokens": 1024,
      "fallbacks": [
        {"model": "claude-opus-5"},
        {"model": "claude-opus-4-8"}
      ],
      "messages": [
        {"role": "user", "content": "How do I prevent buffer overflows in C?"}
      ]
    }'
  ```

  ```bash CLI
  ant beta:messages create \
    --beta server-side-fallback-2026-07-01 \
    --model claude-opus-5-5 \
    --max-tokens 1024 \
    --fallbacks '[{"model": "claude-opus-5"}, {"model": "claude-opus-4-8"}]' \
    --message '{role: user, content: "How do I prevent buffer overflows in C?"}'
  ```

  ```python Python
  client = anthropic.Anthropic()

  response = client.beta.messages.create(
      model="claude-opus-5-5",
      max_tokens=1024,
      fallbacks=[
          {"model": "claude-opus-5"},
          {"model": "claude-opus-4-8"},
      ],
      messages=[
          {
              "role": "user",
              "content": "How do I prevent buffer overflows in C?",
          }
      ],
      betas=["server-side-fallback-2026-07-01"],
  )
  print(response.model)
  ```

  ```typescript TypeScript
  const client = new Anthropic();

  const response = await client.beta.messages.create({
    model: "claude-opus-5-5",
    max_tokens: 1024,
    fallbacks: [{ model: "claude-opus-5" }, { model: "claude-opus-4-8" }],
    messages: [{ role: "user", content: "How do I prevent buffer overflows in C?" }],
    betas: ["server-side-fallback-2026-07-01"]
  });
  console.log(response.model);
  ```

  ```csharp C#
  AnthropicClient client = new();

  var response = await client.Beta.Messages.Create(
      new()
      {
          Model = Model.ClaudeOpus5_5,
          MaxTokens = 1024,
          Fallbacks = new([new(Model.ClaudeOpus5), new(Model.ClaudeOpus4_8)]),
          Messages =
          [
              new BetaUserMessageParam
              {
                  Content = "How do I prevent buffer overflows in C?",
              },
          ],
          Betas = [AnthropicBeta.ServerSideFallback2026_07_01],
      }
  );
  Console.WriteLine(response.Model.Raw());
  ```

  ```go Go
  client := anthropic.NewClient()
  ctx := context.Background()

  params := anthropic.BetaMessageNewParams{
  	Model:     anthropic.ModelClaudeOpus5_5,
  	MaxTokens: 1024,
  	Fallbacks: anthropic.BetaFallbacksParamUnion{
  		OfBetaFallbackArray: []anthropic.BetaFallbackParam{
  			{Model: anthropic.ModelClaudeOpus5},
  			{Model: anthropic.ModelClaudeOpus4_8},
  		},
  	},
  	Messages: []anthropic.BetaMessageParam{
  		anthropic.NewBetaUserMessage(
  			anthropic.NewBetaTextBlock(
  				"How do I prevent buffer overflows in C?",
  			),
  		),
  	},
  	Betas: []anthropic.AnthropicBeta{
  		anthropic.AnthropicBetaServerSideFallback2026_07_01,
  	},
  }
  response, err := client.Beta.Messages.New(ctx, params)
  if err != nil {
  	log.Fatal(err)
  }
  fmt.Println(response.Model)
  ```

  ```java Java
  AnthropicClient client = AnthropicOkHttpClient.fromEnv();

  BetaMessage response = client.beta().messages().create(
      MessageCreateParams.builder()
          .model(Model.CLAUDE_OPUS_5_5)
          .maxTokens(1024)
          .fallbacksOfFallbackParams(List.of(
              BetaFallbackParam.builder().model(Model.CLAUDE_OPUS_5).build(),
              BetaFallbackParam.builder()
                  .model(Model.CLAUDE_OPUS_4_8)
                  .build()))
          .addUserMessage("How do I prevent buffer overflows in C?")
          .addBeta(AnthropicBeta.SERVER_SIDE_FALLBACK_2026_07_01)
          .build());
  IO.println(response.model().asString());
  ```

  ```php PHP
  $client = new Client();

  $response = $client->beta->messages->create(
      model: Model::CLAUDE_OPUS_5_5,
      maxTokens: 1024,
      fallbacks: [
          ['model' => Model::CLAUDE_OPUS_5],
          ['model' => Model::CLAUDE_OPUS_4_8],
      ],
      messages: [
          [
              'role' => 'user',
              'content' => 'How do I prevent buffer overflows in C?',
          ],
      ],
      betas: [AnthropicBeta::SERVER_SIDE_FALLBACK_2026_07_01],
  );
  echo $response->model, PHP_EOL;
  ```

  ```ruby Ruby
  client = Anthropic::Client.new

  response = client.beta.messages.create(
    model: Anthropic::Model::CLAUDE_OPUS_5_5,
    max_tokens: 1024,
    fallbacks: [
      {model: Anthropic::Model::CLAUDE_OPUS_5},
      {model: Anthropic::Model::CLAUDE_OPUS_4_8}
    ],
    messages: [
      {role: "user", content: "How do I prevent buffer overflows in C?"}
    ],
    betas: [Anthropic::AnthropicBeta::SERVER_SIDE_FALLBACK_2026_07_01]
  )
  puts response.model
  ```

  ```rust Rust
  let client = Client::from_env()?;

  let question = BetaMessageParam::user("How do I prevent buffer overflows in C?");
  let params = MessageCreateParams::builder()
      .model(Model::ClaudeOpus5_5)
      .max_tokens(1024)
      .messages([question])
      .fallbacks([
          BetaFallbackParam::new(Model::ClaudeOpus5),
          BetaFallbackParam::new(Model::ClaudeOpus4_8),
      ])
      .add_beta(AnthropicBeta::ServerSideFallback2026_07_01)
      .build();
  let response = client.beta().messages().create(params).await?;
  println!("{}", response.model);
  ```
</CodeGroup>

## Check which model answered

Look for a `fallback_message` entry in `usage.iterations`, which means that a fallback model ran. It answered when `stop_reason` isn’t `refusal`. A `fallback` block marks where one model handed over to the next. In this response, `FALLBACK_MODEL_ID` stands for that model’s ID.

```json Response wrap
{
  "id": "msg_01XFDUDYJgAACzvnptvVoYEL",
  "type": "message",
  "role": "assistant",
  "model": "FALLBACK_MODEL_ID",
  "content": [
    {
      "type": "fallback",
      "from": { "model": "claude-opus-5-5" },
      "to": { "model": "FALLBACK_MODEL_ID" },
      "trigger": { "type": "refusal", "category": "cyber" }
    },
    {
      "type": "text",
      "text": "Start with bounds checks on every copy into a buffer."
    }
  ],
  "stop_reason": "end_turn",
  "stop_sequence": null,
  "stop_details": null,
  "usage": {
    "input_tokens": 412,
    "output_tokens": 264,
    "iterations": [
      {
        "type": "message",
        "model": "claude-opus-5-5",
        "input_tokens": 535,
        "output_tokens": 0,
        "cache_read_input_tokens": 0,
        "cache_creation_input_tokens": 0
      },
      {
        "type": "fallback_message",
        "model": "FALLBACK_MODEL_ID",
        "input_tokens": 412,
        "output_tokens": 264,
        "cache_read_input_tokens": 0,
        "cache_creation_input_tokens": 0
      }
    ]
  }
}
```

For a stream, follow [Streaming a response with server-side fallback](https://platform.claude.com/docs/en/build-with-claude/refusals-and-fallback/examples/streaming-a-response-with-server-side-fallback).

## Continue the conversation

Send the assistant turn back with its `fallback` block in place. Keep the beta and `fallbacks` on later requests. When the first model wrote part of a streamed response, leave out the blocks that [Send the turn back](https://platform.claude.com/docs/en/build-with-claude/refusals-and-fallback/server-side-fallback/responses#send-the-turn-back) lists.

## Considerations

* **Cost:** Each attempt is billed at its own model’s prices. [Server-side fallback pricing](https://platform.claude.com/docs/en/build-with-claude/refusals-and-fallback/server-side-fallback/pricing) shows how to read them.
* **Rate limits:** Each attempt counts against its own model’s limits. If the fallback model has no room, you get the refusal, so size its limits for the refusals that you expect.
* **Excluded categories:** Server-side fallback never retries a `general_harms` or `reasoning_extraction` refusal, even when you name fallback models. [Refusal categories](https://platform.claude.com/docs/en/build-with-claude/refusals-and-fallback/reference/categories#handling-by-category) says how to handle each.
* **Schemas:** With structured outputs or strict tool use, you can receive a refusal with no further fallback attempt. [Structured outputs and strict tool use](https://platform.claude.com/docs/en/build-with-claude/refusals-and-fallback/server-side-fallback/responses#structured-outputs-and-strict-tool-use) in Server-side fallback responses has the cases.
* **Message threads:** On a thread, the API [might skip a fallback model](https://platform.claude.com/docs/en/build-with-claude/message-threads#fallbacks). The SDK’s beta tool runner [uses a thread by default](https://platform.claude.com/docs/en/build-with-claude/message-threads#sdk-helper-handles).
* **Latency:** After a refusal before any output, the time to first byte includes the declined attempt.
* **Changed settings:** A fallback model that lacks your effort level, thinking type, or fast mode uses its own default, with no error.
* **Conflicts:** A request can’t combine `fallbacks` with [batch processing](https://platform.claude.com/docs/en/build-with-claude/batch-processing), a [fallback credit](https://platform.claude.com/docs/en/build-with-claude/fallback-credit) token, or the client-side fallback middleware.
* **Resumable Messages:** With [Resumable Messages](https://platform.claude.com/docs/en/build-with-claude/resumption) turned on, the fallback model starts the interrupted text again. No fallback runs on a request that resumes after `max_tokens` or the server timeout.

## More on server-side fallback

<CardGroup cols={2}>
  <Card title="Server-side fallback pricing" icon="coins" href="https://platform.claude.com/docs/en/build-with-claude/refusals-and-fallback/server-side-fallback/pricing">
    How each attempt of a request is billed, and where the response reports it.
  </Card>

  <Card title="Server-side fallback troubleshooting" icon="tool" href="https://platform.claude.com/docs/en/build-with-claude/refusals-and-fallback/server-side-fallback/troubleshooting">
    Fixes for requests that didn’t fall back, responses from an unexpected model, and errors on the fallbacks field.
  </Card>
</CardGroup>

## Reference

<CardGroup cols={2}>
  <Card title="Server-side fallback requests" icon="file" href="https://platform.claude.com/docs/en/build-with-claude/refusals-and-fallback/server-side-fallback/requests">
    The rules for the fallbacks field, how each attempt’s settings resolve, and how it works with other features.
  </Card>

  <Card title="Server-side fallback responses" icon="file" href="https://platform.claude.com/docs/en/build-with-claude/refusals-and-fallback/server-side-fallback/responses">
    What a response holds after a fallback, with and without streaming, and what to send back on the next turn.
  </Card>
</CardGroup>

## Examples

<CardGroup cols={2}>
  <Card title="Streaming a response with server-side fallback" icon="lightning" href="https://platform.claude.com/docs/en/build-with-claude/refusals-and-fallback/examples/streaming-a-response-with-server-side-fallback">
    Show text as it streams, mark the point where another model takes over, and find the model that answered.
  </Card>
</CardGroup>

## Learn more

<CardGroup cols={2}>
  <Card title="Classifier fallback and billing for Claude Fable 5" icon="book" href="https://platform.claude.com/cookbook/fable-5-fallback-billing-guide">
    Detect a refused request and fall back to another model, on the server or in the SDK.
  </Card>
</CardGroup>

## Availability

Server-side fallback is in beta on select models.

### API support

* **[Managed Agents](https://platform.claude.com/docs/en/managed-agents/overview)**: Not available.

#### Claude API, [Claude Models on Google Cloud (Anthropic managed)](https://platform.claude.com/docs/en/build-with-claude/claude-models-on-google-cloud/anthropic-managed)

| API | Status | Models |
| ----- | ----- | ----- |
| [Messages API](https://platform.claude.com/docs/en/build-with-claude/working-with-messages) | Beta | [Claude Fable 5.2](https://platform.claude.com/docs/en/models/fable-5-2/overview), [Claude Mythos 5.2](https://platform.claude.com/docs/en/models/mythos-5-2/overview), [Claude Fable 5.1](https://platform.claude.com/docs/en/models/fable-5-1/overview), [Claude Mythos 5.1](https://platform.claude.com/docs/en/models/mythos-5-1/overview), [Claude Fable 5](https://platform.claude.com/docs/en/models/fable-5/overview), [Claude Opus 5.6](https://platform.claude.com/docs/en/models/opus-5-6/overview), [Claude Opus 5.5](https://platform.claude.com/docs/en/models/opus-5-5/overview), [Claude Opus 5](https://platform.claude.com/docs/en/models/opus-5/overview), [Claude Sonnet 5.6](https://platform.claude.com/docs/en/models/sonnet-5-6/overview), [Claude Sonnet 5.5](https://platform.claude.com/docs/en/models/sonnet-5-5/overview) |

### Required beta headers

[Beta headers overview](https://platform.claude.com/docs/en/api/beta-headers)

Beta headers allow you to access experimental features and new model capabilities before they become part of the standard API.

* `server-side-fallback-2026-07-01` or `server-side-fallback-2026-06-01`