---
title: Server-side fallback pricing
url: https://platform.claude.com/docs/en/build-with-claude/refusals-and-fallback/server-side-fallback/pricing
description: How each attempt of a request is billed, and where the response reports it.
featureMetadata:
  status: beta
  betaHeader: server-side-fallback-2026-07-01
  supportedModels:
    - claude-fable-5-2
    - claude-mythos-5-2
    - claude-fable-5-1
    - claude-mythos-5-1
    - claude-fable-5
    - claude-opus-5-6
    - claude-opus-5-5
    - claude-opus-5
    - claude-sonnet-5-6
    - claude-sonnet-5-5
  supportedPlatforms:
    Claude API: beta
    Claude Models on Google Cloud (Anthropic managed): beta
---

## Rates

Server-side fallback has no extra charge. Each attempt is billed at the [model prices](https://platform.claude.com/docs/en/about-claude/pricing#model-pricing) of the model that ran it.

| Attempt | Billed |
| ----- | ----- |
| Answered the request | Yes |
| Declined partway through its output | Yes, including output that a non-streaming response leaves out |
| Declined before any output | Only in the [billed categories](https://platform.claude.com/docs/en/build-with-claude/refusals-and-fallback/pricing#rates) |
| Skipped by [sticky routing](https://platform.claude.com/docs/en/build-with-claude/refusals-and-fallback/server-side-fallback/responses#sticky-routing) or couldn’t start | No |

## How usage is counted

`usage.iterations` is the record of each attempt. The top-level `usage` counts describe only the attempt that produced the returned message and never add tokens from different models. Here, `FALLBACK_MODEL_ID` stands for the model that answered.

```json Response
{
  "usage": {
    "input_tokens": 412,
    "output_tokens": 264,
    "iterations": [
      {
        "type": "message",
        "model": "claude-fable-5",
        "input_tokens": 535,
        "output_tokens": 0,
        "cache_read_input_tokens": 0,
        "cache_creation_input_tokens": 0
      },
      {
        "type": "fallback_message",
        "model": "FALLBACK_MODEL_ID",
        "input_tokens": 412,
        "output_tokens": 264,
        "cache_read_input_tokens": 0,
        "cache_creation_input_tokens": 0
      }
    ]
  }
}
```

* A declined attempt reports its tokens whether or not it’s billed. Read its category from `trigger.category` on the `fallback` block that follows it.
* In a stream, text that the first model wrote counts in its output tokens and again in the fallback model’s input tokens.
* The API applies [fallback credit](https://platform.claude.com/docs/en/build-with-claude/fallback-credit) for you. It shows as cache reads in place of cache writes on the fallback attempt’s entry, and it can be zero. A turn that sticky routing served gets none.
* An attempt that runs in fast mode follows [Fast mode pricing](https://platform.claude.com/docs/en/about-claude/pricing#fast-mode-pricing).

## Controlling spend

* **Keep `fallbacks` on later turns:** Sticky routing then skips the first model, so you don’t pay for an attempt that’s likely to be declined.
* **Name your models:** A list tells you in advance which prices can apply. You then keep that list current yourself.
* **Cap an attempt:** Set `max_tokens` or `output_config.effort` on an entry to limit what a fallback model writes.
* **Set the speed:** Set `speed` to `null` on an entry to run it at standard speed and prices.

## More on server-side fallback

<CardGroup cols={2}>
  <Card title="Server-side fallback" icon="arrows-clockwise" href="https://platform.claude.com/docs/en/build-with-claude/refusals-and-fallback/server-side-fallback">
    Have the API retry a refused request on another model and return one response.
  </Card>

  <Card title="Server-side fallback troubleshooting" icon="tool" href="https://platform.claude.com/docs/en/build-with-claude/refusals-and-fallback/server-side-fallback/troubleshooting">
    Fixes for requests that didn’t fall back, responses from an unexpected model, and errors on the fallbacks field.
  </Card>
</CardGroup>

## Reference

<CardGroup cols={2}>
  <Card title="Server-side fallback requests" icon="file" href="https://platform.claude.com/docs/en/build-with-claude/refusals-and-fallback/server-side-fallback/requests">
    The rules for the fallbacks field, how each attempt’s settings resolve, and how it works with other features.
  </Card>

  <Card title="Server-side fallback responses" icon="file" href="https://platform.claude.com/docs/en/build-with-claude/refusals-and-fallback/server-side-fallback/responses">
    What a response holds after a fallback, with and without streaming, and what to send back on the next turn.
  </Card>
</CardGroup>

## Examples

<CardGroup cols={2}>
  <Card title="Streaming a response with server-side fallback" icon="lightning" href="https://platform.claude.com/docs/en/build-with-claude/refusals-and-fallback/examples/streaming-a-response-with-server-side-fallback">
    Show text as it streams, mark the point where another model takes over, and find the model that answered.
  </Card>
</CardGroup>