---
title: Server-side fallback troubleshooting
url: https://platform.claude.com/docs/en/build-with-claude/refusals-and-fallback/server-side-fallback/troubleshooting
description: Fixes for requests that didn't fall back, responses from an unexpected model, and errors on the fallbacks field.
featureMetadata:
  status: beta
  betaHeader: server-side-fallback-2026-07-01
  supportedModels:
    - claude-fable-5-2
    - claude-mythos-5-2
    - claude-fable-5-1
    - claude-mythos-5-1
    - claude-fable-5
    - claude-opus-5-6
    - claude-opus-5-5
    - claude-opus-5
    - claude-sonnet-5-6
    - claude-sonnet-5-5
  supportedPlatforms:
    Claude API: beta
    Claude Models on Google Cloud (Anthropic managed): beta
---

## The response is still a refusal

Read `stop_details` and `usage.iterations` to find the cause, most likely first:

* **A `fallback_message` entry is present:** A fallback model ran and declined too. Rephrase the request.
* **`recommended_model` names a model:** That model was rate limited or overloaded. Send the request to it directly or raise its [rate limits](https://platform.claude.com/docs/en/api/rate-limits).
* **The category is excluded:** Server-side fallback never retries some categories. [Refusal categories](https://platform.claude.com/docs/en/build-with-claude/refusals-and-fallback/reference/categories#handling-by-category) says which ones and what to do instead.
* **The request set `"default"`:** The category might have no recommended model that you can access. If your model has [permitted fallback models](https://platform.claude.com/docs/en/build-with-claude/refusals-and-fallback/reference/fallback-models#permitted-fallback-models), try [naming them in `fallbacks`](https://platform.claude.com/docs/en/build-with-claude/refusals-and-fallback/server-side-fallback#name-your-own-fallback-models).
* **The request is on a message thread:** The API [might skip a fallback model](https://platform.claude.com/docs/en/build-with-claude/message-threads#fallbacks). To fall back to a skipped model, send the full conversation without a thread.
* **The request has a schema:** [Structured outputs and strict tool use](https://platform.claude.com/docs/en/build-with-claude/refusals-and-fallback/server-side-fallback/responses#structured-outputs-and-strict-tool-use) in Server-side fallback responses lists the cases that get no fallback.
* **A tool call was streaming:** A refusal while a tool-use block is open in a stream isn’t retried. Retry it yourself and redeem the [fallback credit](https://platform.claude.com/docs/en/build-with-claude/fallback-credit).

## The fallback model answers, and there’s no `fallback` block

Identify the turn by its `fallback_message` entry. [Sticky routing](https://platform.claude.com/docs/en/build-with-claude/refusals-and-fallback/server-side-fallback/responses#sticky-routing) sent it straight to the fallback model, so no model declined.

## The stream names the wrong model

Read the model from the last `fallback` block’s `to.model`. After a fallback partway through a stream, `message_start` has already named the requested model.

## The fallback answer ignored the effort or thinking setting

Set the field on the `fallbacks` entry. A value that the fallback model doesn’t support falls to that model’s default, with no error. [Settings for each attempt](https://platform.claude.com/docs/en/build-with-claude/refusals-and-fallback/server-side-fallback/requests#settings-for-each-attempt) has the order.

## A rate limit or overload error came back

Retry it as [Retries](https://platform.claude.com/docs/en/api/errors#retries) describes. Only a refusal from a safety classifier triggers a fallback.

## Errors

These are 400 `invalid_request_error` responses.

### Beta is missing

```text wrap
fallbacks: Extra inputs are not permitted
```

* The request has no accepted `server-side-fallback` beta. Send `server-side-fallback-2026-07-01`.
* The platform doesn’t take the field. Use [client-side fallback](https://platform.claude.com/docs/en/build-with-claude/refusals-and-fallback/client-side-fallback).

### Model isn’t a permitted fallback

```text wrap
'{entry}' is not a valid fallback target for '{model}'. See this model's `allowed_fallback_models` on GET /v1/models/{model}.
```

The entry names a model outside the requested model’s list, the requested model itself, or a model that you can’t access. Name one of the [permitted fallback models](https://platform.claude.com/docs/en/build-with-claude/refusals-and-fallback/reference/fallback-models#permitted-fallback-models).

### Model has no fallback models

```text wrap
'{model}' does not support the `fallbacks` parameter.
```

The request lists fallback models for a model that has none, such as Claude Haiku 5.5. Remove `fallbacks` and retry in your client.

### Model is listed twice

```text wrap
`fallbacks[{index}].model` '{entry}' duplicates an earlier entry in the fallback chain.
```

Two entries resolve to the same model. Remove one of them.

### List is too long

```text wrap
fallbacks: List should have at most 3 items after validation, not {count}
```

The list has more than three entries. Keep three or fewer.

### Value isn’t a list

```text wrap
fallbacks: Input should be a valid array
```

* The request sets `"default"` with `server-side-fallback-2026-06-01`. Send `server-side-fallback-2026-07-01` or use a list.
* The value is another string. Send `"default"` or a list of entries.

### Entry has an unsupported field

```text wrap
fallbacks.{index}: '{field}' is not a supported field. Supported: model, max_tokens, output_config, speed, thinking.
```

An entry sets a field that only the request can set. Remove it from the entry.

### Entry sets `between_tools`

```text wrap
fallbacks.{index}.thinking: `thinking.type` "between_tools" cannot be set on a fallback entry; set it on the top-level `thinking` instead
```

An entry’s own `thinking` has the type `between_tools`. Set it on the request or give the entry another type.

### Override isn’t valid

```text wrap
the effective fallback request for '{entry}' is invalid with `fallbacks[].{field}` overridden: {reason}
```

The request, with the entry’s settings applied, isn’t valid for that model. Change the entry’s field as `{reason}` says.

### Batch request

```text wrap
requests[{index}] (custom_id='{custom_id}'): The `fallbacks` parameter is not supported for batch requests.
```

A request in the batch sets `fallbacks`, so the whole batch is rejected. Remove the field and follow [Retrying refused batch requests](https://platform.claude.com/docs/en/build-with-claude/refusals-and-fallback/examples/retrying-refused-batch-requests).

### Microsoft Foundry request

```text wrap
The `fallbacks` parameter is not supported for Azure AI Foundry requests.
```

Server-side fallback is not available on Microsoft Foundry. The message uses another name for it. Use [client-side fallback](https://platform.claude.com/docs/en/build-with-claude/refusals-and-fallback/client-side-fallback) or your own retry.

### Fallback block isn’t accepted

```text wrap
messages.{i}.content.{j}: Input tag 'fallback' found using 'type' does not match any of the expected tags: {tags}
```

The history has a `fallback` block, and the request has no `server-side-fallback` beta. Keep the beta on every request of the conversation.

## Debugging tips

* **Read the attempts:** `usage.iterations` lists each model that ran, in order. The `fallback` blocks give the category of each refusal.
* **Check the list:** Retrieve the model with the beta to see its `allowed_fallback_models`.
* **Ask for help:** Send support the [request ID](https://platform.claude.com/docs/en/api/errors#request-id) and the response’s `stop_details`.

## More on server-side fallback

<CardGroup cols={2}>
  <Card title="Server-side fallback" icon="arrows-clockwise" href="https://platform.claude.com/docs/en/build-with-claude/refusals-and-fallback/server-side-fallback">
    Have the API retry a refused request on another model and return one response.
  </Card>

  <Card title="Server-side fallback pricing" icon="coins" href="https://platform.claude.com/docs/en/build-with-claude/refusals-and-fallback/server-side-fallback/pricing">
    How each attempt of a request is billed, and where the response reports it.
  </Card>
</CardGroup>

## Reference

<CardGroup cols={2}>
  <Card title="Server-side fallback requests" icon="file" href="https://platform.claude.com/docs/en/build-with-claude/refusals-and-fallback/server-side-fallback/requests">
    The rules for the fallbacks field, how each attempt’s settings resolve, and how it works with other features.
  </Card>

  <Card title="Server-side fallback responses" icon="file" href="https://platform.claude.com/docs/en/build-with-claude/refusals-and-fallback/server-side-fallback/responses">
    What a response holds after a fallback, with and without streaming, and what to send back on the next turn.
  </Card>
</CardGroup>

## Examples

<CardGroup cols={2}>
  <Card title="Streaming a response with server-side fallback" icon="lightning" href="https://platform.claude.com/docs/en/build-with-claude/refusals-and-fallback/examples/streaming-a-response-with-server-side-fallback">
    Show text as it streams, mark the point where another model takes over, and find the model that answered.
  </Card>
</CardGroup>
