---
title: Client-side fallback
url: https://platform.claude.com/docs/en/build-with-claude/refusals-and-fallback/client-side-fallback
description: Have the SDK retry a refused request on the models that you list.
featureMetadata:
  status: beta
  supportedModels:
    - claude-fable-5-2
    - claude-mythos-5-2
    - claude-fable-5-1
    - claude-mythos-5-1
    - claude-fable-5
    - claude-mythos-5
    - claude-opus-5-6
    - claude-opus-5-5
    - claude-opus-5
    - claude-sonnet-5-6
    - claude-sonnet-5-5
    - claude-haiku-5-5
  supportedPlatforms:
    Claude API: beta
    Amazon Bedrock: beta
    Amazon Bedrock (bedrock-runtime): beta
    Claude Platform on AWS: beta
    Claude Models on Google Cloud (Anthropic managed): beta
    Claude Models on Google Cloud (Google managed): beta
    Microsoft Foundry: beta
---

> **Client-side fallback is in beta:** The middleware handles calls to the SDK's beta Messages methods.

Let Claude Code add this to your project

```text
/claude-api add client-side fallback to this project, as https://platform.claude.com/docs/en/build-with-claude/refusals-and-fallback/client-side-fallback describes
```

Client-side fallback retries a refused request on the next model in your list, from inside the SDK. It’s [SDK middleware](https://platform.claude.com/docs/en/cli-sdks-libraries/middleware), code that runs around each request. You set it once on the client, and your users get an answer with no retry code in your app.

## When to use client-side fallback

Use client-side fallback when you:

* Call Claude through the SDK, and the API can’t retry for your model or platform
* Want one setting to cover every request that a client sends
* Want to choose the fallback models and keep each conversation on the one that answered

Use [server-side fallback](https://platform.claude.com/docs/en/build-with-claude/refusals-and-fallback/server-side-fallback) when it’s available to you, because it needs one request instead of two. Write the retry yourself, with [fallback credit](https://platform.claude.com/docs/en/build-with-claude/fallback-credit), when you call the API over HTTP or need custom logic.

Client-side fallback is available only on the Messages API. With Managed Agents, handle the refused turn as [Refusals and fallback](https://platform.claude.com/docs/en/build-with-claude/refusals-and-fallback#managed-agents) describes.

## What client-side fallback does

After a refusal, the middleware sends your original request to the next model, until one answers or the list ends. It redeems fallback credit for you, so a cached conversation isn’t billed as a second cache write. When every model declines, you get the last refusal, not an error.

As with server-side fallback, the response names the model that answered, and `fallback` blocks mark the handovers. [Non-streaming](https://platform.claude.com/docs/en/build-with-claude/refusals-and-fallback/client-side-fallback/reference#non-streaming) in Client-side fallback reference lists what differs.

## Basic usage

Add the middleware to the client with your fallback models, then call the beta Messages method. The Python, TypeScript, C#, Go, Java, PHP, and Ruby SDKs have it.

<CodeGroup exclude="shell">
  ```python Python
  from anthropic import Anthropic, BetaRefusalFallbackMiddleware

  client = Anthropic(
      middleware=[
          BetaRefusalFallbackMiddleware([{"model": "claude-opus-4-8"}]),
      ],
  )

  response = client.beta.messages.create(
      model="claude-opus-5-5",
      max_tokens=1024,
      messages=[{"role": "user", "content": "How do I prevent buffer overflows in C?"}],
  )
  print("Served by", response.model)
  ```

  ```typescript TypeScript
  import { betaRefusalFallbackMiddleware } from "@anthropic-ai/sdk";

  const client = new Anthropic({
    middleware: [betaRefusalFallbackMiddleware([{ model: "claude-opus-4-8" }])]
  });

  const response = await client.beta.messages.create({
    model: "claude-opus-5-5",
    max_tokens: 1024,
    messages: [{ role: "user", content: "How do I prevent buffer overflows in C?" }]
  });
  console.log("Served by", response.model);
  ```

  ```csharp C#
  using Anthropic.Helpers;
  // ...

  AnthropicClient client = new()
  {
      Handlers =
      [
          new BetaRefusalFallbackHandler
          {
              Fallbacks = [new(Model.ClaudeOpus4_8)],
          },
      ],
  };

  MessageCreateParams parameters = new()
  {
      Model = Model.ClaudeOpus5_5,
      MaxTokens = 1024,
      Messages =
      [
          new BetaUserMessageParam
          {
              Content = "How do I prevent buffer overflows in C?",
          },
      ],
  };

  var response = await client.Beta.Messages.Create(parameters);
  Console.WriteLine($"Served by {response.Model.Raw()}");
  ```

  ```go Go
  import (
  	// ...
  	"github.com/anthropics/anthropic-sdk-go/v2/lib/betafallback"
  	// ...
  )
  // ...
  	client := anthropic.NewClient(
  		option.WithMiddleware(betafallback.BetaRefusalFallbackMiddleware(
  			[]anthropic.BetaFallbackParam{{Model: anthropic.ModelClaudeOpus4_8}},
  		)),
  	)

  	params := anthropic.BetaMessageNewParams{
  		Model:     anthropic.ModelClaudeOpus5_5,
  		MaxTokens: 1024,
  		Messages: []anthropic.BetaMessageParam{
  			anthropic.NewBetaUserMessage(anthropic.NewBetaTextBlock(
  				"How do I prevent buffer overflows in C?",
  			)),
  		},
  	}

  	response, err := client.Beta.Messages.New(context.Background(), params)
  	if err != nil {
  		log.Fatal(err)
  	}
  	fmt.Println("Served by", response.Model)
  ```

  ```java Java
  import com.anthropic.helpers.BetaRefusalFallbackInterceptor;
  // ...
      AnthropicClient client = AnthropicOkHttpClient.builder()
          .fromEnv()
          .addInterceptor(BetaRefusalFallbackInterceptor.builder()
              .addFallback(Model.CLAUDE_OPUS_4_8)
              .build())
          .build();

      MessageCreateParams params = MessageCreateParams.builder()
          .model(Model.CLAUDE_OPUS_5_5)
          .maxTokens(1024)
          .addUserMessage("How do I prevent buffer overflows in C?")
          .build();

      BetaMessage response = client.beta().messages().create(params);
      IO.println("Served by " + response.model().asString());
  ```

  ```php PHP
  use Anthropic\Lib\Middleware\RefusalFallbackMiddleware;
  // ...

  $fallback = ['model' => Model::CLAUDE_OPUS_4_8];
  $client = new Client(
      requestOptions: [
          'middleware' => [new RefusalFallbackMiddleware([$fallback])],
      ],
  );

  $response = $client->beta->messages->create(
      model: Model::CLAUDE_OPUS_5_5,
      maxTokens: 1024,
      messages: [
          [
              'role' => 'user',
              'content' => 'How do I prevent buffer overflows in C?',
          ],
      ],
  );
  echo "Served by {$response->model}\n";
  ```

  ```ruby Ruby
  fallback = {model: Anthropic::Model::CLAUDE_OPUS_4_8}
  client = Anthropic::Client.new(
    middleware: [Anthropic::BetaRefusalFallbackMiddleware.new([fallback])]
  )

  response = client.beta.messages.create(
    model: Anthropic::Model::CLAUDE_OPUS_5_5,
    max_tokens: 1024,
    messages: [
      {role: "user", content: "How do I prevent buffer overflows in C?"}
    ]
  )
  puts "Served by #{response.model}"
  ```
</CodeGroup>

## Keep a conversation on the fallback model

Create one state object for each conversation and pass it with every request. It records the model that took over, so later turns skip the model that declined.

<CodeGroup exclude="shell">
  ```python Python
  from anthropic import Anthropic, BetaFallbackState, BetaRefusalFallbackMiddleware

  client = Anthropic(
      middleware=[BetaRefusalFallbackMiddleware([{"model": "claude-opus-4-8"}])],
  )
  state = BetaFallbackState()

  with state:
      response = client.beta.messages.create(
          model="claude-opus-5-5",
          max_tokens=1024,
          messages=[
              {
                  "role": "user",
                  "content": "How do I prevent buffer overflows in C?",
              }
          ],
      )
  print("Served by", response.model)
  ```

  ```typescript TypeScript
  import { BetaFallbackState, betaRefusalFallbackMiddleware } from "@anthropic-ai/sdk";

  const client = new Anthropic({
    middleware: [betaRefusalFallbackMiddleware([{ model: "claude-opus-4-8" }])]
  });
  const fallbackState = new BetaFallbackState();

  const response = await client.beta.messages.create(
    {
      model: "claude-opus-5-5",
      max_tokens: 1024,
      messages: [{ role: "user", content: "How do I prevent buffer overflows in C?" }]
    },
    { fallbackState }
  );
  console.log("Served by", response.model);
  ```

  ```csharp C#
  using Anthropic.Helpers;
  // ...

  AnthropicClient client = new()
  {
      Handlers =
      [
          new BetaRefusalFallbackHandler
          {
              Fallbacks = [new(Model.ClaudeOpus4_8)],
          },
      ],
  };
  var fallbackState = BetaFallbackState.Create();

  MessageCreateParams parameters = new()
  {
      Model = Model.ClaudeOpus5_5,
      MaxTokens = 1024,
      Messages =
      [
          new BetaUserMessageParam
          {
              Content = "How do I prevent buffer overflows in C?",
          },
      ],
  };

  using (fallbackState.Use())
  {
      var response = await client.Beta.Messages.Create(parameters);
      Console.WriteLine($"Served by {response.Model.Raw()}");
  }
  ```

  ```go Go
  import (
  	// ...
  	"github.com/anthropics/anthropic-sdk-go/v2/lib/betafallback"
  	// ...
  )
  // ...
  	client := anthropic.NewClient(
  		option.WithMiddleware(betafallback.BetaRefusalFallbackMiddleware(
  			[]anthropic.BetaFallbackParam{{Model: anthropic.ModelClaudeOpus4_8}},
  		)),
  	)
  	conversation := betafallback.WithBetaFallbackState(
  		&betafallback.BetaFallbackState{},
  	)

  	params := anthropic.BetaMessageNewParams{
  		Model:     anthropic.ModelClaudeOpus5_5,
  		MaxTokens: 1024,
  		Messages: []anthropic.BetaMessageParam{
  			anthropic.NewBetaUserMessage(anthropic.NewBetaTextBlock(
  				"How do I prevent buffer overflows in C?",
  			)),
  		},
  	}

  	response, err := client.Beta.Messages.New(
  		context.Background(), params, conversation)
  	if err != nil {
  		log.Fatal(err)
  	}
  	fmt.Println("Served by", response.Model)
  ```

  ```java Java
  import com.anthropic.helpers.BetaFallbackState;
  import com.anthropic.helpers.BetaRefusalFallbackInterceptor;
  // ...
      AnthropicClient client = AnthropicOkHttpClient.builder()
          .fromEnv()
          .addInterceptor(BetaRefusalFallbackInterceptor.builder()
              .addFallback(Model.CLAUDE_OPUS_4_8)
              .build())
          .build();
      RequestOptions conversation = RequestOptions.builder()
          .fallbackState(BetaFallbackState.create())
          .build();

      MessageCreateParams params = MessageCreateParams.builder()
          .model(Model.CLAUDE_OPUS_5_5)
          .maxTokens(1024)
          .addUserMessage("How do I prevent buffer overflows in C?")
          .build();

      BetaMessage response = client.beta().messages().create(params, conversation);
      IO.println("Served by " + response.model().asString());
  ```

  ```php PHP
  use Anthropic\Lib\Middleware\BetaFallbackState;
  use Anthropic\Lib\Middleware\RefusalFallbackMiddleware;
  // ...

  $fallback = ['model' => Model::CLAUDE_OPUS_4_8];
  $client = new Client(
      requestOptions: [
          'middleware' => [new RefusalFallbackMiddleware([$fallback])],
      ],
  );
  $state = new BetaFallbackState();

  $response = $client->beta->messages->create(
      model: Model::CLAUDE_OPUS_5_5,
      maxTokens: 1024,
      messages: [
          [
              'role' => 'user',
              'content' => 'How do I prevent buffer overflows in C?',
          ],
      ],
      requestOptions: ['fallbackState' => $state],
  );
  echo "Served by {$response->model}\n";
  ```

  ```ruby Ruby
  fallback = {model: Anthropic::Model::CLAUDE_OPUS_4_8}
  client = Anthropic::Client.new(
    middleware: [Anthropic::BetaRefusalFallbackMiddleware.new([fallback])]
  )
  state = Anthropic::BetaFallbackState.new

  response = client.beta.messages.create(
    model: Anthropic::Model::CLAUDE_OPUS_5_5,
    max_tokens: 1024,
    messages: [
      {role: "user", content: "How do I prevent buffer overflows in C?"}
    ],
    request_options: {fallback_state: state}
  )
  puts "Served by #{response.model}"
  ```
</CodeGroup>

## Stream through a fallback

Stream as usual and read the model from the final message. The middleware adds the fallback model’s events to the open stream. Some refusals aren’t retried in a stream, so still check the stop reason.<sup>[1](https://platform.claude.com/docs/en/build-with-claude/refusals-and-fallback/client-side-fallback#user-content-fn-haiku)</sup> [Client-side fallback reference](https://platform.claude.com/docs/en/build-with-claude/refusals-and-fallback/client-side-fallback/reference#streaming) lists them.

<CodeGroup exclude="shell">
  ```python Python
  from anthropic import Anthropic, BetaFallbackState, BetaRefusalFallbackMiddleware

  client = Anthropic(
      middleware=[BetaRefusalFallbackMiddleware([{"model": "claude-opus-4-8"}])],
  )
  state = BetaFallbackState()

  with (
      state,
      client.beta.messages.stream(
          model="claude-opus-5-5",
          max_tokens=1024,
          messages=[
              {
                  "role": "user",
                  "content": "How do I prevent buffer overflows in C?",
              }
          ],
      ) as stream,
  ):
      for text in stream.text_stream:
          print(text, end="", flush=True)
      response = stream.get_final_message()
  print("\nServed by", response.model)
  ```

  ```typescript TypeScript
  import { BetaFallbackState, betaRefusalFallbackMiddleware } from "@anthropic-ai/sdk";

  const client = new Anthropic({
    middleware: [betaRefusalFallbackMiddleware([{ model: "claude-opus-4-8" }])]
  });
  const fallbackState = new BetaFallbackState();

  const stream = client.beta.messages
    .stream(
      {
        model: "claude-opus-5-5",
        max_tokens: 1024,
        messages: [{ role: "user", content: "How do I prevent buffer overflows in C?" }]
      },
      { fallbackState }
    )
    .on("text", (text) => process.stdout.write(text));
  const response = await stream.finalMessage();
  console.log("\nServed by", response.model);
  ```

  ```csharp C#
  using Anthropic.Helpers;
  // ...

  AnthropicClient client = new()
  {
      Handlers =
      [
          new BetaRefusalFallbackHandler
          {
              Fallbacks = [new(Model.ClaudeOpus4_8)],
          },
      ],
  };
  var fallbackState = BetaFallbackState.Create();

  MessageCreateParams parameters = new()
  {
      Model = Model.ClaudeOpus5_5,
      MaxTokens = 1024,
      Messages =
      [
          new BetaUserMessageParam
          {
              Content = "How do I prevent buffer overflows in C?",
          },
      ],
  };

  BetaMessageContentAggregator aggregator = new();
  using (fallbackState.Use())
  {
      var events = client.Beta.Messages.CreateStreaming(parameters);
      await foreach (var streamEvent in events.CollectAsync(aggregator))
      {
          if (
              streamEvent.TryPickContentBlockDelta(out var delta)
              && delta.Delta.TryPickText(out var text)
          )
              Console.Write(text.Text);
      }
  }
  var response = aggregator.Message();
  Console.WriteLine($"\nServed by {response.Model.Raw()}");
  ```

  ```go Go
  import (
  	// ...
  	"github.com/anthropics/anthropic-sdk-go/v2/lib/betafallback"
  	// ...
  )
  // ...
  	client := anthropic.NewClient(
  		option.WithMiddleware(betafallback.BetaRefusalFallbackMiddleware(
  			[]anthropic.BetaFallbackParam{{Model: anthropic.ModelClaudeOpus4_8}},
  		)),
  	)
  	conversation := betafallback.WithBetaFallbackState(
  		&betafallback.BetaFallbackState{},
  	)

  	params := anthropic.BetaMessageNewParams{
  		Model:     anthropic.ModelClaudeOpus5_5,
  		MaxTokens: 1024,
  		Messages: []anthropic.BetaMessageParam{
  			anthropic.NewBetaUserMessage(anthropic.NewBetaTextBlock(
  				"How do I prevent buffer overflows in C?",
  			)),
  		},
  	}

  	stream := client.Beta.Messages.NewStreaming(
  		context.Background(), params, conversation)
  	defer stream.Close()
  	var response anthropic.BetaMessage
  	for stream.Next() {
  		event := stream.Current()
  		if err := response.Accumulate(event); err != nil {
  			log.Fatal(err)
  		}
  		delta, ok := event.AsAny().(anthropic.BetaRawContentBlockDeltaEvent)
  		if ok {
  			fmt.Print(delta.Delta.Text)
  		}
  	}
  	if err := stream.Err(); err != nil {
  		log.Fatal(err)
  	}
  	fmt.Println("\nServed by", response.Model)
  ```

  ```java Java
  import com.anthropic.helpers.BetaFallbackState;
  // ...
  import com.anthropic.helpers.BetaRefusalFallbackInterceptor;
  // ...
      AnthropicClient client = AnthropicOkHttpClient.builder()
          .fromEnv()
          .addInterceptor(BetaRefusalFallbackInterceptor.builder()
              .addFallback(Model.CLAUDE_OPUS_4_8)
              .build())
          .build();
      RequestOptions conversation = RequestOptions.builder()
          .fallbackState(BetaFallbackState.create())
          .build();

      MessageCreateParams params = MessageCreateParams.builder()
          .model(Model.CLAUDE_OPUS_5_5)
          .maxTokens(1024)
          .addUserMessage("How do I prevent buffer overflows in C?")
          .build();

      BetaMessageAccumulator accumulator = BetaMessageAccumulator.create();
      try (StreamResponse<BetaRawMessageStreamEvent> stream =
              client.beta().messages().createStreaming(params, conversation)) {
          stream.stream()
              .peek(accumulator::accumulate)
              .forEach(event -> event.contentBlockDelta()
                  .flatMap(delta -> delta.delta().text())
                  .ifPresent(text -> IO.print(text.text())));
      }
      BetaMessage response = accumulator.message();
      IO.println("\nServed by " + response.model().asString());
  ```

  ```php PHP
  use Anthropic\Lib\Middleware\BetaFallbackState;
  use Anthropic\Lib\Middleware\RefusalFallbackMiddleware;
  // ...

  $fallback = ['model' => Model::CLAUDE_OPUS_4_8];
  $client = new Client(
      requestOptions: [
          'middleware' => [new RefusalFallbackMiddleware([$fallback])],
      ],
  );
  $state = new BetaFallbackState();

  $stream = $client->beta->messages->createStream(
      model: Model::CLAUDE_OPUS_5_5,
      maxTokens: 1024,
      messages: [
          [
              'role' => 'user',
              'content' => 'How do I prevent buffer overflows in C?',
          ],
      ],
      requestOptions: ['fallbackState' => $state],
  );
  $accumulator = MessageAccumulator::forBetaMessages();
  foreach ($stream as $event) {
      $accumulator->accumulate($event);
      if ($event instanceof \Anthropic\Beta\Messages\BetaRawContentBlockDeltaEvent
          && $event->delta instanceof \Anthropic\Beta\Messages\BetaTextDelta) {
          echo $event->delta->text;
      }
  }
  $response = $accumulator->message();
  echo "\nServed by {$response->model}\n";
  ```

  ```ruby Ruby
  fallback = {model: Anthropic::Model::CLAUDE_OPUS_4_8}
  client = Anthropic::Client.new(
    middleware: [Anthropic::BetaRefusalFallbackMiddleware.new([fallback])]
  )
  state = Anthropic::BetaFallbackState.new

  stream = client.beta.messages.stream(
    model: Anthropic::Model::CLAUDE_OPUS_5_5,
    max_tokens: 1024,
    messages: [
      {role: "user", content: "How do I prevent buffer overflows in C?"}
    ],
    request_options: {fallback_state: state}
  )
  stream.text.each { |text| print text }
  response = stream.accumulated_message
  puts "\nServed by #{response.model}"
  ```
</CodeGroup>

## Considerations

* **Cost:** Each retry is a separate request at the fallback model’s prices. [Refusals and fallback pricing](https://platform.claude.com/docs/en/build-with-claude/refusals-and-fallback/pricing) says when the refusal is billed too.
* **Any category can be retried:** The middleware doesn’t check the category, so it can also retry `reasoning_extraction` refusals. Change those prompts, as [Reasoning extraction](https://platform.claude.com/docs/en/build-with-claude/refusals-and-fallback/reference/categories#reasoning-extraction) describes.
* **Fast mode:** A retry keeps `speed: "fast"` and can fail on a model that lacks it. [Fallback with fast mode](https://platform.claude.com/docs/en/build-with-claude/refusals-and-fallback/reference/fast-mode#client-side-fallback) shows how to remove it.
* **Conflicts:** A request that sets `fallbacks` raises an error, so send it from a client with no middleware.
* **Message threads:** A retry fails on a request that continues a thread, which the [tool runner](https://platform.claude.com/docs/en/agents-and-tools/tool-use/tool-runner) uses by default. [Message threads](https://platform.claude.com/docs/en/build-with-claude/refusals-and-fallback/client-side-fallback/reference#message-threads) in Client-side fallback reference has the fix.
* **Resumable Messages:** The middleware can’t be combined with `resumption` turned on or with the automatic resume that [SDK helpers](https://platform.claude.com/docs/en/build-with-claude/resumption-special-cases#sdk-helpers) describes.

## More on client-side fallback

<CardGroup cols={2}>
  <Card title="Client-side fallback troubleshooting" icon="tool" href="https://platform.claude.com/docs/en/build-with-claude/refusals-and-fallback/client-side-fallback/troubleshooting">
    Fixes for refusals that the middleware didn’t retry and for errors on the retry.
  </Card>
</CardGroup>

## Reference

<CardGroup cols={2}>
  <Card title="Client-side fallback reference" icon="file" href="https://platform.claude.com/docs/en/build-with-claude/refusals-and-fallback/client-side-fallback/reference">
    The middleware’s names and options in each SDK, its retry rules, and how it differs by language.
  </Card>
</CardGroup>

## Learn more

<CardGroup cols={2}>
  <Card title="Classifier fallback and billing for Claude Fable 5" icon="book" href="https://platform.claude.com/cookbook/fable-5-fallback-billing-guide">
    Detect a refused request and fall back to another model, on the server or in the SDK.
  </Card>
</CardGroup>

## Related topics

<CardGroup cols={2}>
  <Card title="SDK middleware" icon="settings" href="https://platform.claude.com/docs/en/cli-sdks-libraries/middleware">
    Run your own code before the SDK sends each request and after the response arrives.
  </Card>
</CardGroup>

## Footnotes

1. On Claude Haiku 5.5, refusals have no credit token, so the TypeScript, C#, Java, and Ruby SDKs never retry them in a stream. The others retry only before any output, as [Client-side fallback reference](https://platform.claude.com/docs/en/build-with-claude/refusals-and-fallback/client-side-fallback/reference#streaming) shows. [↩](https://platform.claude.com/docs/en/build-with-claude/refusals-and-fallback/client-side-fallback#user-content-fnref-haiku)

## Availability

Client-side fallback is in beta on select models.

### API support

* **[Managed Agents](https://platform.claude.com/docs/en/managed-agents/overview)**: Not available.

#### Claude API, [Claude Models on Google Cloud (Anthropic managed)](https://platform.claude.com/docs/en/build-with-claude/claude-models-on-google-cloud/anthropic-managed), [Claude Models on Google Cloud (Google managed)](https://platform.claude.com/docs/en/build-with-claude/claude-models-on-google-cloud/google-managed), [Microsoft Foundry (hosted on Anthropic)](https://platform.claude.com/docs/en/build-with-claude/claude-in-microsoft-foundry)

| API | Status | Models |
| ----- | ----- | ----- |
| [Messages API](https://platform.claude.com/docs/en/build-with-claude/working-with-messages) | Beta | [Claude Fable 5.2](https://platform.claude.com/docs/en/models/fable-5-2/overview), [Claude Mythos 5.2](https://platform.claude.com/docs/en/models/mythos-5-2/overview), [Claude Fable 5.1](https://platform.claude.com/docs/en/models/fable-5-1/overview), [Claude Mythos 5.1](https://platform.claude.com/docs/en/models/mythos-5-1/overview), [Claude Fable 5](https://platform.claude.com/docs/en/models/fable-5/overview), [Claude Mythos 5](https://platform.claude.com/docs/en/models/mythos-5/overview), [Claude Opus 5.6](https://platform.claude.com/docs/en/models/opus-5-6/overview), [Claude Opus 5.5](https://platform.claude.com/docs/en/models/opus-5-5/overview), [Claude Opus 5](https://platform.claude.com/docs/en/models/opus-5/overview), [Claude Sonnet 5.6](https://platform.claude.com/docs/en/models/sonnet-5-6/overview), [Claude Sonnet 5.5](https://platform.claude.com/docs/en/models/sonnet-5-5/overview), [Claude Haiku 5.5](https://platform.claude.com/docs/en/models/haiku-5-5/overview) |

#### [Amazon Bedrock](https://platform.claude.com/docs/en/build-with-claude/claude-in-amazon-bedrock)

| API | Status | Models |
| ----- | ----- | ----- |
| [Messages API](https://platform.claude.com/docs/en/build-with-claude/working-with-messages) | Beta | Claude Fable 5.1, Claude Mythos 5.1, Claude Fable 5, Claude Mythos 5, Claude Opus 5.5, Claude Opus 5, Claude Sonnet 5.5, Claude Haiku 5.5 |

#### [Amazon Bedrock (bedrock-runtime)](https://platform.claude.com/docs/en/build-with-claude/claude-on-amazon-bedrock-legacy)

| API | Status | Models |
| ----- | ----- | ----- |
| [Messages API](https://platform.claude.com/docs/en/build-with-claude/working-with-messages) | Beta | Claude Fable 5.2, Claude Mythos 5.2, Claude Fable 5.1, Claude Mythos 5.1, Claude Fable 5, Claude Opus 5.6, Claude Opus 5.5, Claude Opus 5, Claude Sonnet 5.6, Claude Sonnet 5.5, Claude Haiku 5.5 |

#### [Claude Platform on AWS](https://platform.claude.com/docs/en/build-with-claude/claude-platform-on-aws)

| API | Status | Models |
| ----- | ----- | ----- |
| [Messages API](https://platform.claude.com/docs/en/build-with-claude/working-with-messages) | Beta | Claude Fable 5.2, Claude Fable 5.1, Claude Fable 5, Claude Opus 5.6, Claude Opus 5.5, Claude Opus 5, Claude Sonnet 5.6, Claude Sonnet 5.5, Claude Haiku 5.5 |

#### [Microsoft Foundry (hosted on Azure)](https://platform.claude.com/docs/en/build-with-claude/claude-in-microsoft-foundry)

| API | Status | Models |
| ----- | ----- | ----- |
| [Messages API](https://platform.claude.com/docs/en/build-with-claude/working-with-messages) | Beta | Claude Opus 5.5, Claude Opus 5, Claude Sonnet 5.6, Claude Sonnet 5.5, Claude Haiku 5.5 |