---
title: Recovering from a rejected fallback credit retry
url: https://platform.claude.com/docs/en/build-with-claude/refusals-and-fallback/examples/recovering-from-a-rejected-fallback-credit-retry
description: Step down through simpler retries when the API rejects a credit token, without running server tools twice.
featureMetadata:
  status: beta
  betaHeader: fallback-credit-2026-07-01
  supportedModels:
    - claude-fable-5-2
    - claude-mythos-5-2
    - claude-fable-5-1
    - claude-mythos-5-1
    - claude-fable-5
    - claude-opus-5-6
    - claude-opus-5-5
    - claude-opus-5
    - claude-sonnet-5-6
    - claude-sonnet-5-5
  supportedPlatforms:
    Claude API: beta
    Amazon Bedrock:
      availability: beta
      note: On Claude Models on Google Cloud (Google managed) and Amazon Bedrock, the token is bound to your caller identity (there are no workspaces).
    Amazon Bedrock (bedrock-runtime):
      availability: beta
      note: On Claude Models on Google Cloud (Google managed) and Amazon Bedrock, the token is bound to your caller identity (there are no workspaces).
    Claude Platform on AWS: beta
    Claude Models on Google Cloud (Anthropic managed): beta
    Claude Models on Google Cloud (Google managed):
      availability: beta
      note: On Claude Models on Google Cloud (Google managed) and Amazon Bedrock, the token is bound to your caller identity (there are no workspaces).
    Microsoft Foundry: beta
---

[Fallback credit](https://platform.claude.com/docs/en/build-with-claude/fallback-credit) bills a retry on another model at cache read prices when the retry sends the refusal’s token. Most retries redeem it the first time. When the API rejects one with a 400 error, send a simpler retry so that the user still gets an answer.

## Try three retries in order

Continue the partial response, then resend the original request with the token, then resend it with no token. Skip the last one when server tools have run.

<CodeGroup exclude="shell">
  ```python Python
  client = anthropic.Anthropic()
  messages: list[BetaMessageParam] = [
      {"role": "user", "content": "How do I prevent buffer overflows in C?"}
  ]


  def send(
      model: str, messages: list[BetaMessageParam], token: str | None = None
  ) -> BetaMessage:
      return client.beta.messages.create(
          model=model,
          max_tokens=1024,
          cache_control={"type": "ephemeral"},
          messages=messages,
          fallback_credit_token=token or anthropic.omit,
          betas=["fallback-credit-2026-07-01"],
      )


  def continuation(content: list[BetaContentBlock]) -> BetaMessageParam:
      blocks = [block for block in content if block.type != "tool_use"]
      if blocks and blocks[-1].type == "text":
          blocks[-1] = blocks[-1].model_copy(update={"text": blocks[-1].text.rstrip()})
      return {"role": "assistant", "content": blocks}


  response = send("claude-opus-5-5", messages)
  details = response.stop_details
  if details and details.type == "refusal":
      token = details.fallback_credit_token
      attempts: list[tuple[list[BetaMessageParam], str | None]] = []
      if token:
          if details.fallback_has_prefill_claim is not False:
              attempts.append(([*messages, continuation(response.content)], token))
          attempts.append((messages, token))
      # A retry with no token would run server tools again
      types = {block.type for block in response.content}
      if types.isdisjoint({"server_tool_use", "mcp_tool_use"}):
          attempts.append((messages, None))

      numbered = enumerate(attempts, start=1)
      for index, (retry_messages, retry_token) in numbered:
          try:
              response = send("claude-opus-4-8", retry_messages, retry_token)
              break
          except anthropic.BadRequestError:
              if index == len(attempts):
                  raise
  print(response.model)
  ```

  ```typescript TypeScript
  const client = new Anthropic();
  const request: Anthropic.Beta.MessageCreateParamsNonStreaming = {
    model: "claude-opus-5-5",
    max_tokens: 1024,
    cache_control: { type: "ephemeral" },
    messages: [{ role: "user", content: "How do I prevent buffer overflows in C?" }],
    betas: ["fallback-credit-2026-07-01"]
  };

  function continuation(
    content: Anthropic.Beta.BetaContentBlock[]
  ): Anthropic.Beta.BetaMessageParam {
    const blocks = content.filter((block) => block.type !== "tool_use");
    const last = blocks.at(-1);
    if (last?.type === "text") {
      blocks[blocks.length - 1] = { ...last, text: last.text.trimEnd() };
    }
    return { role: "assistant", content: blocks };
  }

  let response = await client.beta.messages.create(request);
  const details = response.stop_details;
  if (details?.type === "refusal") {
    const plain = { ...request, model: "claude-opus-4-8" };
    const attempts: (typeof request)[] = [];
    if (details.fallback_credit_token) {
      const withToken = {
        ...plain,
        fallback_credit_token: details.fallback_credit_token
      };
      if (details.fallback_has_prefill_claim !== false) {
        const messages = [...request.messages, continuation(response.content)];
        attempts.push({ ...withToken, messages });
      }
      attempts.push(withToken);
    }
    // A retry with no token would run server tools again
    const ranTools = response.content.some(
      (block) => block.type === "server_tool_use" || block.type === "mcp_tool_use"
    );
    if (!ranTools) {
      attempts.push(plain);
    }

    for (const [index, attempt] of attempts.entries()) {
      try {
        response = await client.beta.messages.create(attempt);
        break;
      } catch (error) {
        if (!(error instanceof Anthropic.BadRequestError)) {
          throw error;
        }
        if (index === attempts.length - 1) {
          throw error;
        }
      }
    }
  }
  console.log(response.model);
  ```

  ```csharp C#
  AnthropicClient client = new();
  MessageCreateParams request = new()
  {
      Model = Model.ClaudeOpus5_5,
      MaxTokens = 1024,
      CacheControl = new BetaCacheControlEphemeral(),
      Messages =
      [
          new BetaUserMessageParam
          {
              Content = "How do I prevent buffer overflows in C?",
          },
      ],
      Betas = [AnthropicBeta.FallbackCredit2026_07_01],
  };

  static BetaMessageParam Continuation(BetaMessage refused)
  {
      var blocks = JsonArray.Create(refused.RawData["content"])!;
      blocks.RemoveAll(block => (string?)block?["type"] == "tool_use");
      if (blocks is [.., JsonObject last]
          && (string?)last["type"] == "text")
          last["text"] = ((string)last["text"]!).TrimEnd();
      return new BetaAssistantMessageParam
      {
          Content = new BetaMessageContentParam(
              JsonSerializer.SerializeToElement(blocks)),
      };
  }

  var response = await client.Beta.Messages.Create(request);
  if (response.StopDetails is { } stop
      && stop.TryPickRefusal(out var details))
  {
      var plain = request with { Model = Model.ClaudeOpus4_8 };
      List<MessageCreateParams> attempts = [];
      if (details.FallbackCreditToken is string token)
      {
          var withToken = plain with { FallbackCreditToken = token };
          if (details.FallbackHasPrefillClaim is not false)
              attempts.Add(
                  withToken with
                  {
                      Messages =
                      [
                          .. request.Messages,
                          Continuation(response),
                      ],
                  }
              );
          attempts.Add(withToken);
      }
      // A retry with no token would run server tools again
      var ranTools = response.Content.Any(block =>
          block.TryPickServerToolUse(out _)
          || block.TryPickMcpToolUse(out _)
      );
      if (!ranTools)
          attempts.Add(plain);

      foreach (var (index, attempt) in attempts.Index())
      {
          try
          {
              response = await client.Beta.Messages.Create(attempt);
              break;
          }
          catch (AnthropicBadRequestException)
              when (index < attempts.Count - 1) { }
      }
  }
  Console.WriteLine(response.Model.Raw());
  ```

  ```go Go
  func continuation(
  	refused *anthropic.BetaMessage,
  ) anthropic.BetaMessageParam {
  	turn := refused.ToParam()
  	blocks := slices.DeleteFunc(turn.OfAssistant.Content,
  		func(block anthropic.BetaContentBlockParamUnion) bool {
  			return block.OfToolUse != nil
  		})
  	if len(blocks) > 0 {
  		if text := blocks[len(blocks)-1].OfText; text != nil {
  			text.Text = strings.TrimRightFunc(text.Text, unicode.IsSpace)
  		}
  	}
  	turn.OfAssistant.Content = blocks
  	return turn
  }

  func main() {
  	ctx := context.Background()
  	client := anthropic.NewClient()
  	request := anthropic.BetaMessageNewParams{
  		Model:        anthropic.ModelClaudeOpus5_5,
  		MaxTokens:    1024,
  		CacheControl: anthropic.NewBetaCacheControlEphemeralParam(),
  		Messages: []anthropic.BetaMessageParam{
  			anthropic.NewBetaUserMessage(
  				anthropic.NewBetaTextBlock(
  					"How do I prevent buffer overflows in C?",
  				),
  			),
  		},
  		Betas: []anthropic.AnthropicBeta{
  			anthropic.AnthropicBetaFallbackCredit2026_07_01,
  		},
  	}

  	response, err := client.Beta.Messages.New(ctx, request)
  	if err != nil {
  		log.Fatal(err)
  	}
  	if response.StopReason == anthropic.BetaStopReasonRefusal {
  		details := response.StopDetails
  		plain := request
  		plain.Model = anthropic.ModelClaudeOpus4_8
  		var attempts []anthropic.BetaMessageNewParams
  		if token := details.FallbackCreditToken; token != "" {
  			withToken := plain
  			credit := anthropic.String(token)
  			withToken.FallbackCreditToken.OfString = credit
  			if details.FallbackHasPrefillClaim ||
  				!details.JSON.FallbackHasPrefillClaim.Valid() {
  				continued := withToken
  				continued.Messages = append(
  					slices.Clone(request.Messages),
  					continuation(response),
  				)
  				attempts = append(attempts, continued)
  			}
  			attempts = append(attempts, withToken)
  		}
  		// A retry with no token would run server tools again
  		ranTools := slices.ContainsFunc(response.Content,
  			func(block anthropic.BetaContentBlockUnion) bool {
  				return block.Type == "server_tool_use" ||
  					block.Type == "mcp_tool_use"
  			})
  		if !ranTools {
  			attempts = append(attempts, plain)
  		}

  		for index, attempt := range attempts {
  			retried, err := client.Beta.Messages.New(ctx, attempt)
  			if err == nil {
  				response = retried
  				break
  			}
  			apiErr, ok := errors.AsType[*anthropic.Error](err)
  			if !ok || apiErr.StatusCode != 400 ||
  				index == len(attempts)-1 {
  				log.Fatal(err)
  			}
  		}
  	}
  	fmt.Println(response.Model)
  }
  ```

  ```java Java
  List<BetaContentBlockParam> continuation(BetaMessage refused) {
      List<BetaContentBlockParam> blocks = new ArrayList<>(
          refused.content().stream()
              .filter(block -> !block.isToolUse())
              .map(BetaContentBlock::toParam)
              .toList());
      if (!blocks.isEmpty() && blocks.getLast().isText()) {
          var last = blocks.removeLast().asText();
          blocks.add(BetaContentBlockParam.ofText(
              last.toBuilder().text(last.text().stripTrailing()).build()));
      }
      return blocks;
  }

  void main() {
      AnthropicClient client = AnthropicOkHttpClient.fromEnv();
      MessageCreateParams request = MessageCreateParams.builder()
          .model(Model.CLAUDE_OPUS_5_5)
          .maxTokens(1024)
          .cacheControl(BetaCacheControlEphemeral.builder().build())
          .addUserMessage("How do I prevent buffer overflows in C?")
          .addBeta(AnthropicBeta.FALLBACK_CREDIT_2026_07_01)
          .build();

      BetaMessage response = client.beta().messages().create(request);
      var refusal =
          response.stopDetails().flatMap(BetaStopDetails::refusal);
      if (refusal.orElse(null) instanceof BetaRefusalStopDetails details) {
          MessageCreateParams plain = request.toBuilder()
              .model(Model.CLAUDE_OPUS_4_8)
              .build();
          List<MessageCreateParams> attempts = new ArrayList<>();
          if (details.fallbackCreditToken().orElse(null)
                  instanceof String token) {
              MessageCreateParams withToken = plain.toBuilder()
                  .fallbackCreditToken(token)
                  .build();
              if (details.fallbackHasPrefillClaim().orElse(true)) {
                  attempts.add(withToken.toBuilder()
                      .addAssistantMessageOfContentBlockParams(
                          continuation(response))
                      .build());
              }
              attempts.add(withToken);
          }
          // A retry with no token would run server tools again
          boolean ranTools = response.content().stream()
              .anyMatch(block ->
                  block.isServerToolUse() || block.isMcpToolUse());
          if (!ranTools) {
              attempts.add(plain);
          }

          for (MessageCreateParams attempt : attempts) {
              try {
                  response = client.beta().messages().create(attempt);
                  break;
              } catch (BadRequestException error) {
                  if (attempt == attempts.getLast()) {
                      throw error;
                  }
              }
          }
      }
      IO.println(response.model().asString());
  }
  ```

  ```php PHP
  $client = new Client();
  $request = [
      'model' => Model::CLAUDE_OPUS_5_5,
      'maxTokens' => 1024,
      'cacheControl' => ['type' => 'ephemeral'],
      'messages' => [
          [
              'role' => 'user',
              'content' => 'How do I prevent buffer overflows in C?',
          ],
      ],
      'betas' => [AnthropicBeta::FALLBACK_CREDIT_2026_07_01],
  ];
  $continuation = function (BetaMessage $refused): BetaAssistantMessageParam {
      $blocks = array_values(array_filter(
          $refused->content,
          fn ($block) => $block->type !== 'tool_use',
      ));
      $last = end($blocks);
      if ($last instanceof \Anthropic\Beta\Messages\BetaTextBlock) {
          $trimmed = $last->withText(rtrim($last->text));
          $blocks[count($blocks) - 1] = $trimmed;
      }

      return BetaAssistantMessageParam::fromArray(['content' => $blocks]);
  };

  $response = $client->beta->messages->create(...$request);
  $details = $response->stopDetails;
  if ($details instanceof \Anthropic\Beta\Messages\BetaRefusalStopDetails) {
      $plain = [...$request, 'model' => Model::CLAUDE_OPUS_4_8];
      $attempts = [];
      if ($details->fallbackCreditToken !== null) {
          $withToken = [
              ...$plain,
              'fallbackCreditToken' => $details->fallbackCreditToken,
          ];
          if ($details->fallbackHasPrefillClaim !== false) {
              $messages = [
                  ...$request['messages'],
                  $continuation($response),
              ];
              $attempts[] = [...$withToken, 'messages' => $messages];
          }
          $attempts[] = $withToken;
      }
      // A retry with no token would run server tools again
      $types = array_map(fn ($block) => $block->type, $response->content);
      $serverTypes = ['server_tool_use', 'mcp_tool_use'];
      if (array_intersect($types, $serverTypes) === []) {
          $attempts[] = $plain;
      }

      foreach ($attempts as $index => $attempt) {
          try {
              $response = $client->beta->messages->create(...$attempt);
              break;
          } catch (\Anthropic\Core\Exceptions\BadRequestException $error) {
              if ($index === array_key_last($attempts)) {
                  throw $error;
              }
          }
      }
  }
  echo $response->model, PHP_EOL;
  ```

  ```ruby Ruby
  client = Anthropic::Client.new
  request = {
    model: Anthropic::Model::CLAUDE_OPUS_5_5,
    max_tokens: 1024,
    cache_control: {type: :ephemeral},
    messages: [
      {role: "user", content: "How do I prevent buffer overflows in C?"}
    ],
    betas: [Anthropic::AnthropicBeta::FALLBACK_CREDIT_2026_07_01]
  }

  def continuation(content)
    blocks = content.map(&:to_h).reject do |block|
      block[:type] == :tool_use
    end
    last = blocks.last
    if last && last[:type] == :text
      blocks[-1] = last.merge(text: last[:text].rstrip)
    end
    {role: "assistant", content: blocks}
  end

  response = client.beta.messages.create(**request)
  details = response.stop_details
  if details.is_a?(Anthropic::Beta::BetaRefusalStopDetails)
    plain = request.merge(model: Anthropic::Model::CLAUDE_OPUS_4_8)
    attempts = []
    if (token = details.fallback_credit_token)
      with_token = plain.merge(fallback_credit_token: token)
      if details.fallback_has_prefill_claim != false
        messages = [*request[:messages], continuation(response.content)]
        attempts << with_token.merge(messages: messages)
      end
      attempts << with_token
    end
    # A retry with no token would run server tools again
    types = response.content.map(&:type)
    unless types.intersect?([:server_tool_use, :mcp_tool_use])
      attempts << plain
    end

    attempts.each_with_index do |attempt, index|
      response = client.beta.messages.create(**attempt)
      break
    rescue Anthropic::Errors::BadRequestError
      raise if index == attempts.length - 1
    end
  end
  puts response.model
  ```

  ```rust Rust
  fn continuation(refused: &BetaMessage) -> BetaMessage {
      let mut turn = refused.clone();
      turn.content
          .retain(|block| !matches!(block, BetaContentBlock::ToolUse(_)));
      if let Some(BetaContentBlock::Text(block)) = turn.content.last_mut() {
          block.text.truncate(block.text.trim_end().len());
      }
      turn
  }

  #[tokio::main]
  async fn main() -> anthropic::Result<()> {
      let client = Client::from_env()?;
      let messages = client.beta().messages();
      let question = BetaMessageParam::user("How do I prevent buffer overflows in C?");
      let request = MessageCreateParams::builder()
          .model(Model::ClaudeOpus5_5)
          .max_tokens(1024)
          .messages([question])
          .cache_control(BetaCacheControlEphemeral::new())
          .add_beta(AnthropicBeta::FallbackCredit2026_07_01)
          .build();

      let mut response = messages.create(&request).await?;
      if let Some(BetaStopDetails::Refusal(details)) = &response.stop_details {
          let plain = request.model(Model::ClaudeOpus4_8);
          let mut attempts = Vec::new();
          if let Some(token) = &details.fallback_credit_token {
              let with_token = plain.clone().fallback_credit_token(token);
              if details.fallback_has_prefill_claim != Some(false) {
                  attempts.push(with_token.clone().add_message(continuation(&response)));
              }
              attempts.push(with_token);
          }
          // A retry with no token would run server tools again
          let ran_tools = response.content.iter().any(|block| {
              matches!(
                  block,
                  BetaContentBlock::ServerToolUse(_) | BetaContentBlock::McpToolUse(_)
              )
          });
          if !ran_tools {
              attempts.push(plain);
          }

          let count = attempts.len();
          for (index, attempt) in attempts.into_iter().enumerate() {
              match messages.create(attempt).await {
                  Err(CallError::Api(error)) if error.status() == 400 && index + 1 < count => {}
                  result => {
                      response = result?;
                      break;
                  }
              }
          }
      }
      println!("{}", response.model);
      Ok(())
  }
  ```
</CodeGroup>

## What you’ll notice

* **A missing flag still continues:** The code continues the response unless `fallback_has_prefill_claim` is `false`, because some [cloud platforms](https://platform.claude.com/docs/en/build-with-claude/fallback-credit/redemption#cloud-platforms) can leave it out.
* **Only a 400 error steps down:** A 529 error that says redemption is temporarily unavailable keeps the token. The SDK retries it.
* **The last retry gives up the credit:** It goes through at the normal price.
* **Server tools stop the steps:** The error reaches your code, which can show the cost or ask before it runs them again.

## More on fallback credit

<CardGroup cols={2}>
  <Card title="Fallback credit" icon="scales" href="https://platform.claude.com/docs/en/build-with-claude/fallback-credit">
    Retry a refused request on another model without paying to cache the conversation twice.
  </Card>

  <Card title="Fallback credit pricing" icon="coins" href="https://platform.claude.com/docs/en/build-with-claude/fallback-credit/pricing">
    What the credit takes off a retry’s bill, and where the response shows it.
  </Card>

  <Card title="Fallback credit troubleshooting" icon="tool" href="https://platform.claude.com/docs/en/build-with-claude/fallback-credit/troubleshooting">
    Fixes for a missing token, a credit that didn’t apply, and each error that a retry can return.
  </Card>
</CardGroup>

## Reference

<CardGroup cols={2}>
  <Card title="Fallback credit redemption" icon="file" href="https://platform.claude.com/docs/en/build-with-claude/fallback-credit/redemption">
    When a refusal has a credit token, what a retry must match, and how each mode and platform handles it.
  </Card>
</CardGroup>