---
title: Refusals and fallback examples
url: https://platform.claude.com/docs/en/build-with-claude/refusals-and-fallback/examples
description: See refusal handling and fallback in use, with a sample and its result.
---

<CardGroup cols={2}>
  <Card title="Retrying a refused request on another model" icon="arrows-clockwise" href="https://platform.claude.com/docs/en/build-with-claude/refusals-and-fallback/examples/retrying-a-refused-request-on-another-model">
    Detect a refusal in your own code, send the request to a second model, and keep the conversation there.
  </Card>

  <Card title="Streaming a response with server-side fallback" icon="lightning" href="https://platform.claude.com/docs/en/build-with-claude/refusals-and-fallback/examples/streaming-a-response-with-server-side-fallback">
    Show text as it streams, mark the point where another model takes over, and find the model that answered.
  </Card>

  <Card title="Recovering from a rejected fallback credit retry" icon="scales" href="https://platform.claude.com/docs/en/build-with-claude/refusals-and-fallback/examples/recovering-from-a-rejected-fallback-credit-retry">
    Step down through simpler retries when the API rejects a credit token, without running server tools twice.
  </Card>

  <Card title="Retrying refused batch requests" icon="stack" href="https://platform.claude.com/docs/en/build-with-claude/refusals-and-fallback/examples/retrying-refused-batch-requests">
    Find the refused requests in a batch’s results and send them to another model in a second batch.
  </Card>

  <Card title="Classifier fallback and billing for Claude Fable 5" icon="book" href="https://platform.claude.com/cookbook/fable-5-fallback-billing-guide">
    Detect a refused request and fall back to another model, on the server or in the SDK.
  </Card>
</CardGroup>