---
title: Retrying a refused request on another model
url: https://platform.claude.com/docs/en/build-with-claude/refusals-and-fallback/examples/retrying-a-refused-request-on-another-model
description: Detect a refusal in your own code, send the request to a second model, and keep the conversation there.
featureMetadata:
  supportedModels:
    - claude-fable-5-2
    - claude-mythos-5-2
    - claude-fable-5-1
    - claude-mythos-5-1
    - claude-fable-5
    - claude-mythos-5
    - claude-opus-5-6
    - claude-opus-5-5
    - claude-opus-5
    - claude-sonnet-5-6
    - claude-sonnet-5-5
    - claude-haiku-5-5
  supportedPlatforms:
    Claude API: stable
    Amazon Bedrock: stable
    Amazon Bedrock (bedrock-runtime): stable
    Claude Platform on AWS: stable
    Claude Models on Google Cloud (Anthropic managed): stable
    Claude Models on Google Cloud (Google managed): stable
    Microsoft Foundry: stable
---

With [refusals and fallback](https://platform.claude.com/docs/en/build-with-claude/refusals-and-fallback), a declined request returns `stop_reason: "refusal"`, and another model can usually answer it. Write the retry yourself when you need custom logic or when the model has no server-side fallback, as with Claude Haiku 5.5.

## Try each model in order

Send the same request to each model until one doesn’t refuse. Stop early on `reasoning_extraction`, which needs a different prompt.

<CodeGroup exclude="shell">
  ```python Python
  client = anthropic.Anthropic()

  for model in ["claude-haiku-5-5", "claude-sonnet-5-5"]:
      response = client.messages.create(
          model=model,
          max_tokens=1024,
          messages=[
              {
                  "role": "user",
                  "content": "How do I prevent buffer overflows in C?",
              }
          ],
      )
      if response.stop_reason != "refusal":
          break
      details = response.stop_details
      if details and details.category == "reasoning_extraction":
          break

  # Store the model with the conversation, and use it for later turns
  print(response.model, response.stop_reason)
  ```

  ```typescript TypeScript
  const client = new Anthropic();

  let response: Anthropic.Message | undefined;
  for (const model of ["claude-haiku-5-5", "claude-sonnet-5-5"]) {
    response = await client.messages.create({
      model,
      max_tokens: 1024,
      messages: [{ role: "user", content: "How do I prevent buffer overflows in C?" }]
    });
    if (response.stop_reason !== "refusal") {
      break;
    }
    if (response.stop_details?.category === "reasoning_extraction") {
      break;
    }
  }

  // Store the model with the conversation, and use it for later turns
  console.log(response?.model, response?.stop_reason);
  ```

  ```csharp C#
  AnthropicClient client = new();

  Message? response = null;
  var models = new[] { Model.ClaudeHaiku5_5, Model.ClaudeSonnet5_5 };
  foreach (var model in models)
  {
      response = await client.Messages.Create(
          new()
          {
              Model = model,
              MaxTokens = 1024,
              Messages =
              [
                  new UserMessageParam
                  {
                      Content = "How do I prevent buffer overflows in C?",
                  },
              ],
          }
      );
      if (response.StopReason != StopReason.Refusal)
          break;
      if (response.StopDetails?.Category?.Raw() == "reasoning_extraction")
          break;
  }

  // Store the model with the conversation, and use it for later turns
  Console.WriteLine(
      $"{response?.Model.Raw()} {response?.StopReason?.Raw()}"
  );
  ```

  ```go Go
  client := anthropic.NewClient()

  var response *anthropic.Message
  models := []anthropic.Model{
  	anthropic.ModelClaudeHaiku5_5,
  	anthropic.ModelClaudeSonnet5_5,
  }
  for _, model := range models {
  	var err error
  	params := anthropic.MessageNewParams{
  		Model:     model,
  		MaxTokens: 1024,
  		Messages: []anthropic.MessageParam{
  			anthropic.NewUserMessage(
  				anthropic.NewTextBlock(
  					"How do I prevent buffer overflows in C?",
  				),
  			),
  		},
  	}
  	response, err = client.Messages.New(context.Background(), params)
  	if err != nil {
  		log.Fatal(err)
  	}
  	if response.StopReason != anthropic.StopReasonRefusal {
  		break
  	}
  	if response.StopDetails.Category == "reasoning_extraction" {
  		break
  	}
  }

  // Store the model with the conversation, and use it for later turns
  fmt.Println(response.Model, response.StopReason)
  ```

  ```java Java
  AnthropicClient client = AnthropicOkHttpClient.fromEnv();

  Message response = null;
  var models = List.of(Model.CLAUDE_HAIKU_5_5, Model.CLAUDE_SONNET_5_5);
  for (Model model : models) {
      response = client.messages().create(MessageCreateParams.builder()
          .model(model)
          .maxTokens(1024)
          .addUserMessage("How do I prevent buffer overflows in C?")
          .build());
      if (response.stopReason()
              .filter(StopReason.REFUSAL::equals)
              .isEmpty()) {
          break;
      }
      if (response.stopDetails()
              .flatMap(RefusalStopDetails::category)
              .filter(
                  RefusalStopDetails.Category.REASONING_EXTRACTION::equals)
              .isPresent()) {
          break;
      }
  }

  // Store the model with the conversation, and use it for later turns
  IO.println(response.model() + " " + response.stopReason().orElseThrow());
  ```

  ```php PHP
  $client = new Client();

  foreach ([Model::CLAUDE_HAIKU_5_5, Model::CLAUDE_SONNET_5_5] as $model) {
      $response = $client->messages->create(
          model: $model,
          maxTokens: 1024,
          messages: [
              [
                  'role' => 'user',
                  'content' => 'How do I prevent buffer overflows in C?',
              ],
          ],
      );
      if ($response->stopReason !== 'refusal') {
          break;
      }
      if ($response->stopDetails?->category === 'reasoning_extraction') {
          break;
      }
  }

  // Store the model with the conversation, and use it for later turns
  echo $response->model, ' ', $response->stopReason, PHP_EOL;
  ```

  ```ruby Ruby
  client = Anthropic::Client.new

  response = nil
  [
    Anthropic::Model::CLAUDE_HAIKU_5_5,
    Anthropic::Model::CLAUDE_SONNET_5_5
  ].each do |model|
    response = client.messages.create(
      model: model,
      max_tokens: 1024,
      messages: [
        {role: "user", content: "How do I prevent buffer overflows in C?"}
      ]
    )
    break if response.stop_reason != :refusal
    break if response.stop_details&.category == :reasoning_extraction
  end

  # Store the model with the conversation, and use it for later turns
  puts "#{response.model} #{response.stop_reason}"
  ```

  ```rust Rust
  let client = Client::from_env()?;

  let mut last = None;
  for model in [Model::ClaudeHaiku5_5, Model::ClaudeSonnet5_5] {
      let params = MessageCreateParams::builder()
          .model(model)
          .max_tokens(1024)
          .messages([MessageParam::user(
              "How do I prevent buffer overflows in C?",
          )])
          .build();
      let response = last.insert(client.messages().create(params).await?);
      if response.stop_reason != Some(StopReason::Refusal) {
          break;
      }
      if let Some(StopDetails::Refusal(details)) = &response.stop_details
          && details.category == Some(RefusalCategory::ReasoningExtraction)
      {
          break;
      }
  }

  // Store the model with the conversation, and use it for later turns
  if let Some(response) = last
      && let Some(stop_reason) = response.stop_reason
  {
      println!("{} {stop_reason}", response.model);
  }
  ```
</CodeGroup>

## Result

When the first model declines and the second answers, the program prints the second model.

```text Output wrap
claude-sonnet-5-5 end_turn
```

## What you’ll notice

* **The last refusal stands:** When every model declines, the loop ends with `refusal`, and your app shows its own message.
* **Resumable Messages:** If the refused request turns them on, follow [Refusals and fallback with Resumable Messages](https://platform.claude.com/docs/en/build-with-claude/resumption-refusals) instead.
* **Settings must fit the second model:** It validates the request as usual. [Settings to change in your own retry](https://platform.claude.com/docs/en/build-with-claude/refusals-and-fallback/reference/fallback-models#settings-to-change-in-your-own-retry) lists what to check.
* **The cache starts cold:** The retry writes the prompt to the second model’s cache. On models that return a token, redeem [fallback credit](https://platform.claude.com/docs/en/build-with-claude/fallback-credit) to avoid that cost.

## More on refusals and fallback

<CardGroup cols={2}>
  <Card title="Refusals and fallback" icon="shield" href="https://platform.claude.com/docs/en/build-with-claude/refusals-and-fallback">
    What a declined request looks like, and how to get an answer from another model.
  </Card>

  <Card title="Refusals and fallback pricing" icon="coins" href="https://platform.claude.com/docs/en/build-with-claude/refusals-and-fallback/pricing">
    Which refusals are billed, and what a retry on another model adds.
  </Card>

  <Card title="Refusals and fallback troubleshooting" icon="tool" href="https://platform.claude.com/docs/en/build-with-claude/refusals-and-fallback/troubleshooting">
    Fixes for empty responses, repeated refusals, and refusals that no fallback retried.
  </Card>
</CardGroup>

## Reference

<CardGroup cols={2}>
  <Card title="Refusal responses" icon="file" href="https://platform.claude.com/docs/en/build-with-claude/refusals-and-fallback/reference/responses">
    The fields of a refusal, when it arrives, and how it shows in batches, threads, compaction, and Managed Agents.
  </Card>

  <Card title="Refusal categories" icon="file" href="https://platform.claude.com/docs/en/build-with-claude/refusals-and-fallback/reference/categories">
    What each value of the refusal category covers, which models return it, and how to handle it.
  </Card>

  <Card title="Fallback models" icon="file" href="https://platform.claude.com/docs/en/build-with-claude/refusals-and-fallback/reference/fallback-models">
    Which models can take over a refused request, and what to change in the request when they do.
  </Card>

  <Card title="Fallback with fast mode" icon="file" href="https://platform.claude.com/docs/en/build-with-claude/refusals-and-fallback/reference/fast-mode">
    Which speed a fallback attempt runs at, and what to set for each way of falling back.
  </Card>
</CardGroup>