---
title: Retrying refused batch requests
url: https://platform.claude.com/docs/en/build-with-claude/refusals-and-fallback/examples/retrying-refused-batch-requests
description: Find the refused requests in a batch's results and send them to another model in a second batch.
featureMetadata:
  supportedModels:
    - claude-fable-5-2
    - claude-mythos-5-2
    - claude-fable-5-1
    - claude-mythos-5-1
    - claude-fable-5
    - claude-mythos-5
    - claude-opus-5-6
    - claude-opus-5-5
    - claude-opus-5
    - claude-sonnet-5-6
    - claude-sonnet-5-5
    - claude-haiku-5-5
  supportedPlatforms:
    Claude API: stable
    Amazon Bedrock: stable
    Amazon Bedrock (bedrock-runtime): stable
    Claude Platform on AWS: stable
    Claude Models on Google Cloud (Anthropic managed): stable
    Claude Models on Google Cloud (Google managed): stable
    Microsoft Foundry: stable
---

[Batch processing](https://platform.claude.com/docs/en/build-with-claude/batch-processing) runs many Messages API requests asynchronously and returns one result for each. A request that a safety classifier declines comes back as `succeeded`, with the stop reason `refusal`. Batches have no server-side fallback, so collect those requests and send them to another model.

## Resubmit the refused requests

Set `MESSAGE_BATCH_ID` to the ID of a batch that has ended. Results don’t include the original request, so look it up by `custom_id`.

<CodeGroup exclude="shell">
  ```python Python
  client = anthropic.Anthropic()
  batch_id = os.environ["MESSAGE_BATCH_ID"]
  prompts = {
      "question-1": "How do I prevent buffer overflows in C?",
      "question-2": "What does a firewall do?",
  }

  retries: list[Request] = []
  for entry in client.messages.batches.results(batch_id):
      result = entry.result
      if result.type == "succeeded" and result.message.stop_reason == "refusal":
          retries.append(
              {
                  "custom_id": entry.custom_id,
                  "params": {
                      "model": "claude-opus-4-8",
                      "max_tokens": 1024,
                      "messages": [
                          {
                              "role": "user",
                              "content": prompts[entry.custom_id],
                          },
                      ],
                  },
              }
          )

  if retries:
      batch = client.messages.batches.create(requests=retries)
      print(batch.id)
  ```

  ```typescript TypeScript
  const client = new Anthropic();
  const batchId = process.env.MESSAGE_BATCH_ID!;
  const prompts: Record<string, string> = {
    "question-1": "How do I prevent buffer overflows in C?",
    "question-2": "What does a firewall do?"
  };

  const retries: Anthropic.Messages.BatchCreateParams.Request[] = [];
  const results = await client.messages.batches.results(batchId);
  for await (const entry of results) {
    const { result } = entry;
    if (result.type === "succeeded" && result.message.stop_reason === "refusal") {
      retries.push({
        custom_id: entry.custom_id,
        params: {
          model: "claude-opus-4-8",
          max_tokens: 1024,
          messages: [{ role: "user", content: prompts[entry.custom_id] }]
        }
      });
    }
  }

  if (retries.length > 0) {
    const batch = await client.messages.batches.create({
      requests: retries
    });
    console.log(batch.id);
  }
  ```

  ```csharp C#
  AnthropicClient client = new();
  var batchId = Environment.GetEnvironmentVariable("MESSAGE_BATCH_ID")!;
  Dictionary<string, string> prompts = new()
  {
      ["question-1"] = "How do I prevent buffer overflows in C?",
      ["question-2"] = "What does a firewall do?",
  };

  List<Request> retries = [];
  var results = client.Messages.Batches.ResultsStreaming(batchId);
  await foreach (var entry in results)
  {
      if (
          entry.Result.TryPickSucceeded(out var succeeded)
          && succeeded.Message.StopReason == StopReason.Refusal
      )
      {
          retries.Add(
              new()
              {
                  CustomID = entry.CustomID,
                  Params = new()
                  {
                      Model = Model.ClaudeOpus4_8,
                      MaxTokens = 1024,
                      Messages =
                      [
                          new UserMessageParam
                          {
                              Content = prompts[entry.CustomID],
                          },
                      ],
                  },
              }
          );
      }
  }

  if (retries.Count > 0)
  {
      var batch = await client.Messages.Batches.Create(
          new() { Requests = retries }
      );
      Console.WriteLine(batch.ID);
  }
  ```

  ```go Go
  ctx := context.Background()
  client := anthropic.NewClient()
  batchID := os.Getenv("MESSAGE_BATCH_ID")
  prompts := map[string]string{
  	"question-1": "How do I prevent buffer overflows in C?",
  	"question-2": "What does a firewall do?",
  }

  var retries []anthropic.MessageBatchNewParamsRequest
  results := client.Messages.Batches.ResultsStreaming(
  	ctx, batchID, anthropic.MessageBatchResultsParams{},
  )
  for results.Next() {
  	entry := results.Current()
  	result := entry.Result.AsAny()
  	succeeded, ok := result.(anthropic.MessageBatchSucceededResult)
  	if ok && succeeded.Message.StopReason == anthropic.StopReasonRefusal {
  		retries = append(retries, anthropic.MessageBatchNewParamsRequest{
  			CustomID: entry.CustomID,
  			Params: anthropic.MessageBatchNewParamsRequestParams{
  				Model:     anthropic.ModelClaudeOpus4_8,
  				MaxTokens: 1024,
  				Messages: []anthropic.MessageParam{
  					anthropic.NewUserMessage(
  						anthropic.NewTextBlock(prompts[entry.CustomID]),
  					),
  				},
  			},
  		})
  	}
  }
  if err := results.Err(); err != nil {
  	log.Fatal(err)
  }

  if len(retries) > 0 {
  	params := anthropic.MessageBatchNewParams{Requests: retries}
  	batch, err := client.Messages.Batches.New(ctx, params)
  	if err != nil {
  		log.Fatal(err)
  	}
  	fmt.Println(batch.ID)
  }
  ```

  ```java Java
  AnthropicClient client = AnthropicOkHttpClient.fromEnv();
  String batchId = System.getenv("MESSAGE_BATCH_ID");
  Map<String, String> prompts = Map.of(
      "question-1", "How do I prevent buffer overflows in C?",
      "question-2", "What does a firewall do?");

  List<BatchCreateParams.Request> retries;
  try (StreamResponse<MessageBatchIndividualResponse> results =
          client.messages().batches().resultsStreaming(batchId)) {
      retries = results.stream()
          .filter(entry -> entry.result().succeeded()
              .flatMap(succeeded -> succeeded.message().stopReason())
              .filter(StopReason.REFUSAL::equals)
              .isPresent())
          .map(entry -> BatchCreateParams.Request.builder()
              .customId(entry.customId())
              .params(BatchCreateParams.Request.Params.builder()
                  .model(Model.CLAUDE_OPUS_4_8)
                  .maxTokens(1024)
                  .addUserMessage(prompts.get(entry.customId()))
                  .build())
              .build())
          .toList();
  }

  if (!retries.isEmpty()) {
      var batch = client.messages().batches().create(
          BatchCreateParams.builder().requests(retries).build());
      IO.println(batch.id());
  }
  ```

  ```php PHP
  $client = new Client();
  $batchId = (string) getenv('MESSAGE_BATCH_ID');
  $prompts = [
      'question-1' => 'How do I prevent buffer overflows in C?',
      'question-2' => 'What does a firewall do?',
  ];

  $retries = [];
  $results = $client->messages->batches->resultsStream(
      messageBatchID: $batchId,
  );
  foreach ($results as $entry) {
      $result = $entry->result;
      if ($result instanceof \Anthropic\Messages\Batches\MessageBatchSucceededResult
          && $result->message->stopReason === 'refusal') {
          $retries[] = [
              'customID' => $entry->customID,
              'params' => [
                  'model' => Model::CLAUDE_OPUS_4_8,
                  'maxTokens' => 1024,
                  'messages' => [
                      [
                          'role' => 'user',
                          'content' => $prompts[$entry->customID],
                      ],
                  ],
              ],
          ];
      }
  }

  if ($retries !== []) {
      $batch = $client->messages->batches->create(requests: $retries);
      echo $batch->id, PHP_EOL;
  }
  ```

  ```ruby Ruby
  client = Anthropic::Client.new
  batch_id = ENV.fetch("MESSAGE_BATCH_ID")
  prompts = {
    "question-1" => "How do I prevent buffer overflows in C?",
    "question-2" => "What does a firewall do?"
  }

  retries = []
  client.messages.batches.results_streaming(batch_id).each do |entry|
    result = entry.result
    next unless result.is_a?(Anthropic::Messages::MessageBatchSucceededResult) &&
      result.message.stop_reason == :refusal

    retries << {
      custom_id: entry.custom_id,
      params: {
        model: Anthropic::Model::CLAUDE_OPUS_4_8,
        max_tokens: 1024,
        messages: [{role: "user", content: prompts.fetch(entry.custom_id)}]
      }
    }
  end

  unless retries.empty?
    batch = client.messages.batches.create(requests: retries)
    puts batch.id
  end
  ```

  ```rust Rust
  let client = Client::from_env()?;
  let batch_id = std::env::var("MESSAGE_BATCH_ID").expect("MESSAGE_BATCH_ID is set");
  let prompts = HashMap::from([
      ("question-1", "How do I prevent buffer overflows in C?"),
      ("question-2", "What does a firewall do?"),
  ]);

  let mut retries = Vec::new();
  let mut results = client.messages().batches().results(batch_id).await?;
  while let Some(entry) = results.try_next().await? {
      if let MessageBatchResult::Succeeded(result) = &entry.result
          && result.message.stop_reason == Some(StopReason::Refusal)
      {
          let question = MessageParam::user(prompts[entry.custom_id.as_str()]);
          let params = BatchCreateRequestParams::new(Model::ClaudeOpus4_8, [question], 1024);
          let request = BatchCreateRequest::builder()
              .custom_id(entry.custom_id)
              .params(params)
              .build();
          retries.push(request);
      }
  }

  if !retries.is_empty() {
      let batch = client.messages().batches().create(retries).await?;
      println!("{}", batch.id);
  }
  ```
</CodeGroup>

## What you’ll notice

* **No credit token:** A batch refusal has no [fallback credit](https://platform.claude.com/docs/en/build-with-claude/fallback-credit), so the retry pays to write any cache again.
* **Direct requests work too:** For a few refusals, send them as normal requests and skip the wait.
* **Settings must fit the second model:** Thinking blocks can stay in the history. [Settings to change in your own retry](https://platform.claude.com/docs/en/build-with-claude/refusals-and-fallback/reference/fallback-models#settings-to-change-in-your-own-retry) lists the fields to check.
* **One category needs a new prompt:** Leave out refusals for [reasoning extraction](https://platform.claude.com/docs/en/build-with-claude/refusals-and-fallback/reference/categories#reasoning-extraction), because another model isn’t the fix.