---
title: Client-side fallback reference
url: https://platform.claude.com/docs/en/build-with-claude/refusals-and-fallback/client-side-fallback/reference
description: The middleware's names and options in each SDK, its retry rules, and how it differs by language.
featureMetadata:
  status: beta
  supportedModels:
    - claude-fable-5-2
    - claude-mythos-5-2
    - claude-fable-5-1
    - claude-mythos-5-1
    - claude-fable-5
    - claude-mythos-5
    - claude-opus-5-6
    - claude-opus-5-5
    - claude-opus-5
    - claude-sonnet-5-6
    - claude-sonnet-5-5
    - claude-haiku-5-5
  supportedPlatforms:
    Claude API: beta
    Amazon Bedrock: beta
    Amazon Bedrock (bedrock-runtime): beta
    Claude Platform on AWS: beta
    Claude Models on Google Cloud (Anthropic managed): beta
    Claude Models on Google Cloud (Google managed): beta
    Microsoft Foundry: beta
---

## Names

| SDK | Middleware | State | Pass the state with |
| ----- | ----- | ----- | ----- |
| Python | `BetaRefusalFallbackMiddleware` | `BetaFallbackState()` | `with state:` |
| TypeScript | `betaRefusalFallbackMiddleware()` | `new BetaFallbackState()` | The `fallbackState` request option |
| C# | `BetaRefusalFallbackHandler` | `BetaFallbackState.Create()` | `using (state.Use())` |
| Go | `betafallback.BetaRefusalFallbackMiddleware()` | `&betafallback.BetaFallbackState{}` | `betafallback.WithBetaFallbackState(state)` |
| Java | `BetaRefusalFallbackInterceptor` | `BetaFallbackState.create()` | `RequestOptions.builder().fallbackState(state)` |
| PHP | `RefusalFallbackMiddleware` | `new BetaFallbackState()` | The `fallbackState` request option or the constructor’s `state` |
| Ruby | `Anthropic::BetaRefusalFallbackMiddleware` | `Anthropic::BetaFallbackState.new` | `request_options: {fallback_state: state}` |

The Rust SDK and the `ant` CLI don’t have the middleware.

## Options

| Option | SDKs | Default | Description |
| ----- | ----- | ----- | ----- |
| Fallback list | All | None | Entries in the shape of a [`fallbacks` entry](https://platform.claude.com/docs/en/api/beta/messages/create#create.fallbacks), tried in order. An empty list turns the middleware off |
| `betas` | Python, TypeScript, C#, Java, Ruby | `fallback-credit-2026-07-01` | Betas added to every request that the middleware handles. An empty list sends none, and refusals then have no credit token |
| `onError` | TypeScript | Logs the error | Called when a streamed refusal reaches your code, with `kind` set to `no_credit_token`, `chain_exhausted`, or `request_failed` |
| `onFallback` | PHP | None | Called before each retry, with the refused message, the entry, and its index |

The Go and PHP SDKs always send `fallback-credit-2026-07-01`.

## Requests that it handles

* It handles Create a Message calls through the beta namespace, with or without streaming. Other calls pass through untouched. The PHP clients for Amazon Bedrock (`bedrock-mantle`) and Microsoft Foundry have no beta namespace, so write the retry yourself there.
* It retries only on `stop_reason: "refusal"`, in any category. An error on the first request comes back as usual.
* A request that sets `fallbacks` raises an SDK error before anything is sent.
* A retry passes through only the middleware that’s registered after this one. Register it on the client so that it gets the request before a cloud platform’s client rewrites it.

## Entries

Each retry starts from your original request and applies one entry. Entries never build on each other.

| In the entry | In the retry |
| ----- | ----- |
| A field with a value | Replaces the request’s value |
| A field set to `null` | Removed |
| A field left out | The request’s value |
| `output_config` | The same three rules, for each subfield |

* The list has no length limit and can name any model. A model outside the [permitted fallback models](https://platform.claude.com/docs/en/build-with-claude/refusals-and-fallback/reference/fallback-models#permitted-fallback-models) answers at the normal price, with no credit.
* The middleware doesn’t adjust settings for the fallback model, so an unsupported effort level or `speed` returns that model’s 400 error. Set them on the entry.
* `thinking: {"type": "between_tools"}` is the exception. It’s sent as `disabled`, unless the entry’s own `thinking` [applies](https://platform.claude.com/docs/en/build-with-claude/refusals-and-fallback/client-side-fallback/reference#streaming).
* A request that leaves out `thinking` gets the fallback model’s default, which is no thinking on Claude Opus 4.8. To keep thinking, send `{"type": "adaptive"}` on the request.
* The credit token is sent with `mode: "best_effort"`, so a token that fails doesn’t fail the retry.

## Non-streaming

The middleware retries every refusal, with or without a token. The message that you get starts with one `fallback` block for each handover, and its `usage` is the last request’s. When the list ends, you get the last refusal unchanged.

| When a retry returns an error | SDKs |
| ----- | ----- |
| The error is raised | Python, TypeScript, Java |
| The error is raised. After a 400 error, a retry that had a token is first sent once more without it | Go, PHP |
| The next entry runs, and the last entry’s error is raised. After a 400 error, a retry with a token and entry fields other than `model` is first sent once more without the token | C# |
| The next entry runs, and you get the refusal if the last entry fails | Ruby |

The PHP SDK adds a `fallback` block only for a retry that carried a token, and it then also fills `usage.iterations`.

## Streaming

The middleware adds the fallback model’s events to the open stream: one `message_start`, a `fallback` block at each handover, and `usage.iterations` in the final `message_delta`. When the refusal allows it, the fallback model continues the partial output. If the API rejects that form, the middleware sends the retry once without it.

| Case | Python, Go, PHP | TypeScript, C#, Java, Ruby |
| ----- | ----- | ----- |
| Refusal with a credit token | Retried | Retried |
| Refusal with no token, before any output | Retried | Returned to you |
| Refusal with no token, partway through | Returned to you | Returned to you |
| Entry fields that apply | All | `model` and `speed` only |

[When a refusal has a token](https://platform.claude.com/docs/en/build-with-claude/fallback-credit/redemption#when-a-refusal-has-a-token) lists the conditions. A fallback request that fails is skipped, and the token moves to the next entry. If every entry fails, you get the refusal.

## History

The middleware removes `fallback` blocks from the history before it sends a request, so you can store responses unchanged. A client with no middleware sends them as they are, and the API then needs a `server-side-fallback` beta.

| SDKs | Other blocks removed from a turn that has a `fallback` block |
| ----- | ----- |
| C#, Go, Java | Before the last `fallback` block: thinking blocks, `connector_text`, every `tool_use`, and each `server_tool_use` with no result |
| Python, TypeScript, Ruby | Nothing. After a fallback partway through a stream, [leave out those blocks](https://platform.claude.com/docs/en/build-with-claude/refusals-and-fallback/server-side-fallback/responses#send-the-turn-back) yourself |
| PHP | Unanswered `tool_use` blocks, on streaming requests. Leave out the other blocks yourself |

Thinking blocks in other turns pass through unchanged, and the API drops the ones that the fallback model can’t read, as [Which model switches keep the reasoning](https://platform.claude.com/docs/en/build-with-claude/preserved-thinking#which-model-switches-keep-reasoning) lists.

## Message threads

The middleware changes `model` and keeps `thread`. A [message thread](https://platform.claude.com/docs/en/build-with-claude/message-threads) keeps one model, so the retry of a continue request fails with `thread_fingerprint_mismatch`. Send requests without `thread`. The [tool runner](https://platform.claude.com/docs/en/agents-and-tools/tool-use/tool-runner) uses a thread by default, so [turn off the thread](https://platform.claude.com/docs/en/build-with-claude/message-threads#sdk-helper-more).

## State

* The state holds the position of the entry that took over. Requests that share it start at that entry.
* Use one state for each conversation or for any wider scope that should move together.
* With no state, every request starts at the model that you requested. Every SDK but Go logs one warning.
* The state is in memory. To keep it across processes, store its index and set it on a new state. It’s `index` in Python, TypeScript, PHP, and Ruby, `Index` in C#, `Index()` and `SetIndex()` in Go, and `index()` in Java.
* The index is a position, so a state used with a shorter list raises an error.

## More on client-side fallback

<CardGroup cols={2}>
  <Card title="Client-side fallback" icon="code" href="https://platform.claude.com/docs/en/build-with-claude/refusals-and-fallback/client-side-fallback">
    Have the SDK retry a refused request on the models that you list.
  </Card>

  <Card title="Client-side fallback troubleshooting" icon="tool" href="https://platform.claude.com/docs/en/build-with-claude/refusals-and-fallback/client-side-fallback/troubleshooting">
    Fixes for refusals that the middleware didn’t retry and for errors on the retry.
  </Card>
</CardGroup>