---
title: Fallback models
url: https://platform.claude.com/docs/en/build-with-claude/refusals-and-fallback/reference/fallback-models
description: Which models can take over a refused request, and what to change in the request when they do.
featureMetadata:
  supportedModels:
    - claude-fable-5-2
    - claude-mythos-5-2
    - claude-fable-5-1
    - claude-mythos-5-1
    - claude-fable-5
    - claude-mythos-5
    - claude-opus-5-6
    - claude-opus-5-5
    - claude-opus-5
    - claude-sonnet-5-6
    - claude-sonnet-5-5
    - claude-haiku-5-5
  supportedPlatforms:
    Claude API: stable
    Amazon Bedrock: stable
    Amazon Bedrock (bedrock-runtime): stable
    Claude Platform on AWS: stable
    Claude Models on Google Cloud (Anthropic managed): stable
    Claude Models on Google Cloud (Google managed): stable
    Microsoft Foundry: stable
---

## Permitted fallback models

Two things need a permitted fallback model of the model that you requested: an entry in a `fallbacks` list and a retry that redeems fallback credit. A retry with no token can go to any model.

| Requested model | Permitted fallback models |
| ----- | ----- |
| Claude Fable 5.2 | `claude-fable-5-1`, `claude-opus-5`, `claude-opus-4-8` |
| Claude Fable 5.1 | `claude-opus-5`, `claude-opus-4-8` |
| Claude Fable 5 | `claude-opus-5`, `claude-opus-4-8` |
| Claude Opus 5.6 | `claude-opus-5-5`, `claude-opus-5`, `claude-opus-4-8` |
| Claude Opus 5.5 | `claude-opus-5`, `claude-opus-4-8` |
| Claude Opus 5 | `claude-opus-4-8` |
| Claude Sonnet 5.6 | `claude-sonnet-5-5`, `claude-sonnet-5` |
| Claude Sonnet 5.5 | `claude-sonnet-5` |
| Claude Haiku 5.5 | None |

* Every entry of a list is checked against the requested model’s row, not the previous entry’s.
* A model that you can’t access counts as not permitted.
* On Amazon Bedrock and Claude Models on Google Cloud (Google managed), Claude Fable 5.1 accepts only the credit from a `cryptanalysis` refusal.
* Claude Haiku 5.5 has no server-side fallback and no fallback credit. With `fallbacks: "default"`, a declined request stays declined, and a list returns a 400 error. A retry after its refusal pays the full price of writing the fallback model’s cache.

## Look up the list

On the Claude API, Claude Platform on AWS, and Claude Models on Google Cloud (Anthropic managed), the [Models API](https://platform.claude.com/docs/en/models/overview#using-the-models-api) returns the list. Send a `server-side-fallback` beta on the request. A `fallback-credit` beta alone leaves the field out.

(See `beta_model_info.allowed_fallback_models` on `beta/models` in [the API reference](https://platform.claude.com/docs/en/api/beta/models#beta_model_info.allowed_fallback_models).)

The Models API doesn’t publish the routing that `fallbacks: "default"` uses. For Claude Sonnet 5.5, it retries `cyber` and `frontier_llm` refusals on Claude Sonnet 5, and no other category. For Claude Sonnet 5.6, it retries `cyber` and `frontier_llm` refusals on Claude Sonnet 5, `bio` and `cryptanalysis` refusals on Claude Sonnet 5.5, and no other category.

## Thinking blocks

No permitted fallback model can read the thinking of the model that declined, so it answers without that reasoning. The API drops the blocks that a model can’t read, returns no error, and doesn’t bill them.

| Retry | Earlier `thinking` and `redacted_thinking` blocks |
| ----- | ----- |
| Server-side or client-side fallback | Handled for you |
| Your own retry, with a credit token | Send them unchanged. Removing them fails the match |
| Your own retry, with no token | Leave them in or remove them. Leave them in when the fallback model can read them |

[Which model switches keep the reasoning](https://platform.claude.com/docs/en/build-with-claude/preserved-thinking#which-model-switches-keep-reasoning) lists which models read which blocks. For example, some models read Claude Haiku 5.5’s blocks.

## Settings to change in your own retry

The fallback model validates the retry as it would any request, so check the fields that depend on the model. For example, Claude Haiku 5.5 accepts forced tool use, and Claude Sonnet 5.5 rejects it.

| Setting | Change |
| ----- | ----- |
| `model` | The fallback model’s ID on your platform |
| `thinking: {"type": "between_tools"}` | Only Claude Sonnet 5.5 accepts it. Leave out `thinking` or set a type that the fallback model accepts. A credit token survives only the first, and only if the refused request sent `server-side-fallback-2026-07-01` |
| No `thinking` field | Claude Opus 4.8 then runs without thinking. To keep it, send `{"type": "adaptive"}` on the first request too, because adding it only on the retry fails a credit token’s match |
| `speed: "fast"` | Delete it, unless you have fast mode on the fallback model. [Fallback with fast mode](https://platform.claude.com/docs/en/build-with-claude/refusals-and-fallback/reference/fast-mode) has the rules |
| `output_config.effort` | Use one of the fallback model’s [effort levels](https://platform.claude.com/docs/en/build-with-claude/effort#effort-levels) |
| `fallbacks` | Remove it when you send a credit token |
| `system` messages in `messages` | Claude Sonnet 5 doesn’t support them. Leave them out of the retry, send no credit token, and [keep them in your history](https://platform.claude.com/docs/en/build-with-claude/preserved-thinking#unchosen-switches-details) |
| [Per-message effort](https://platform.claude.com/docs/en/build-with-claude/effort-per-message#feature-availability) | Claude Opus 4.8 and Claude Sonnet 5 lack it. With no credit token, leave the message out of the retry. With one, leave it in for Claude Opus 4.8. For Claude Sonnet 5, or if the retry returns a 400 error for the message, leave out the message and the token |
| [Async tools](https://platform.claude.com/docs/en/agents-and-tools/tool-use/async-tools) | The fallback model must support them |

When you redeem a credit, change only what [Fields that must match](https://platform.claude.com/docs/en/build-with-claude/fallback-credit/redemption#fields-that-must-match) allows.

## Later turns

Keep the conversation on the model that answered. Server-side fallback does this with [sticky routing](https://platform.claude.com/docs/en/build-with-claude/refusals-and-fallback/server-side-fallback/responses#sticky-routing), and client-side fallback does it with its [fallback state](https://platform.claude.com/docs/en/build-with-claude/refusals-and-fallback/client-side-fallback/reference#state). Back on the model that you first requested, Claude reads both models’ thinking, apart from the pairs that work only on the [cloud platforms](https://platform.claude.com/docs/en/build-with-claude/preserved-thinking#account-bound-thinking) that Preserved thinking lists.

## More on refusals and fallback

<CardGroup cols={2}>
  <Card title="Refusals and fallback" icon="shield" href="https://platform.claude.com/docs/en/build-with-claude/refusals-and-fallback">
    What a declined request looks like, and how to get an answer from another model.
  </Card>

  <Card title="Refusals and fallback pricing" icon="coins" href="https://platform.claude.com/docs/en/build-with-claude/refusals-and-fallback/pricing">
    Which refusals are billed, and what a retry on another model adds.
  </Card>

  <Card title="Refusals and fallback troubleshooting" icon="tool" href="https://platform.claude.com/docs/en/build-with-claude/refusals-and-fallback/troubleshooting">
    Fixes for empty responses, repeated refusals, and refusals that no fallback retried.
  </Card>
</CardGroup>

## More reference

<CardGroup cols={2}>
  <Card title="Refusal responses" icon="file" href="https://platform.claude.com/docs/en/build-with-claude/refusals-and-fallback/reference/responses">
    The fields of a refusal, when it arrives, and how it shows in batches, threads, compaction, and Managed Agents.
  </Card>

  <Card title="Refusal categories" icon="file" href="https://platform.claude.com/docs/en/build-with-claude/refusals-and-fallback/reference/categories">
    What each value of the refusal category covers, which models return it, and how to handle it.
  </Card>

  <Card title="Fallback with fast mode" icon="file" href="https://platform.claude.com/docs/en/build-with-claude/refusals-and-fallback/reference/fast-mode">
    Which speed a fallback attempt runs at, and what to set for each way of falling back.
  </Card>
</CardGroup>

## Examples

<CardGroup cols={2}>
  <Card title="Retrying a refused request on another model" icon="arrows-clockwise" href="https://platform.claude.com/docs/en/build-with-claude/refusals-and-fallback/examples/retrying-a-refused-request-on-another-model">
    Detect a refusal in your own code, send the request to a second model, and keep the conversation there.
  </Card>
</CardGroup>