---
title: Fallback with fast mode
url: https://platform.claude.com/docs/en/build-with-claude/refusals-and-fallback/reference/fast-mode
description: Which speed a fallback attempt runs at, and what to set for each way of falling back.
featureMetadata:
  supportedModels:
    - claude-fable-5-2
    - claude-mythos-5-2
    - claude-fable-5-1
    - claude-mythos-5-1
    - claude-fable-5
    - claude-mythos-5
    - claude-opus-5-6
    - claude-opus-5-5
    - claude-opus-5
    - claude-sonnet-5-6
    - claude-sonnet-5-5
    - claude-haiku-5-5
  supportedPlatforms:
    Claude API: stable
    Amazon Bedrock: stable
    Amazon Bedrock (bedrock-runtime): stable
    Claude Platform on AWS: stable
    Claude Models on Google Cloud (Anthropic managed): stable
    Claude Models on Google Cloud (Google managed): stable
    Microsoft Foundry: stable
---

## Server-side fallback

An attempt runs and is billed at fast speed if the request sets `speed: "fast"` and you have [fast mode](https://platform.claude.com/docs/en/build-with-claude/fast-mode#feature-availability) on that model. Otherwise, or when its fast mode rate limit is reached, it runs at standard speed. A `speed` on the entry overrides this.

| `speed` on the entry | The attempt runs at |
| ----- | ----- |
| Not set | Fast where it’s available and has room. Otherwise, standard |
| `null` | Standard, with the `server-side-fallback-2026-07-01` beta. With `server-side-fallback-2026-06-01`, it counts as not set |
| `"standard"` | Standard |
| `"fast"` | Fast only. On a model with no fast mode, the whole request returns a 400 error. If your fast mode limit on that model is 0 or reached, you get the previous refusal |

* With `fallbacks: "default"`, no entry can set `speed`. Name your models to control it.
* An attempt that’s refused at fast speed and runs at standard speed counts as two requests against that model’s requests-per-minute limit.

To send `null`, use the SDK’s form:

| SDK | Entry with a `null` speed |
| ----- | ----- |
| Python | `{"model": model, "speed": None}` |
| TypeScript | `{ model, speed: null }` |
| C# | `new BetaFallbackParam(model) { Speed = null }` |
| Go | `ExtraFields: map[string]any{"speed": nil}` |
| Java | `.speed(Optional.empty())` |
| PHP | `BetaFallbackParam::with(model: $model)->withSpeed(null)` |
| Ruby | `{model: model, speed: nil}` |
| Rust | `Nullable::Null` |

## Client-side fallback

Set `speed` to `null`, not `"standard"`, on each entry. An entry that leaves it out retries at `"fast"`, which returns a 400 error on a model with no fast mode. If that retry gets a 429 or 529 error instead, the middleware sends it once more without `speed`. An entry with `"fast"` stays fast only.

With this client, a refused fast mode request goes to Claude Opus 4.8 at standard speed.

<CodeGroup exclude="shell">
  ```python Python
  from anthropic import Anthropic, BetaRefusalFallbackMiddleware

  client = Anthropic(
      middleware=[
          # None removes speed from the retry
          BetaRefusalFallbackMiddleware([{"model": "claude-opus-4-8", "speed": None}]),
      ],
  )

  response = client.beta.messages.create(
      model="claude-opus-5-5",
      max_tokens=1024,
      speed="fast",
      messages=[{"role": "user", "content": "How do I prevent buffer overflows in C?"}],
  )
  print("Served by", response.model)
  ```

  ```typescript TypeScript
  import { betaRefusalFallbackMiddleware } from "@anthropic-ai/sdk";

  const client = new Anthropic({
    // null removes speed from the retry
    middleware: [betaRefusalFallbackMiddleware([{ model: "claude-opus-4-8", speed: null }])]
  });

  const response = await client.beta.messages.create({
    model: "claude-opus-5-5",
    max_tokens: 1024,
    speed: "fast",
    messages: [{ role: "user", content: "How do I prevent buffer overflows in C?" }]
  });
  console.log("Served by", response.model);
  ```

  ```csharp C#
  using Anthropic.Helpers;
  // ...

  AnthropicClient client = new()
  {
      Handlers =
      [
          new BetaRefusalFallbackHandler
          {
              // A null Speed removes speed from the retry
              Fallbacks = [new(Model.ClaudeOpus4_8) { Speed = null }],
          },
      ],
  };

  MessageCreateParams parameters = new()
  {
      Model = Model.ClaudeOpus5_5,
      MaxTokens = 1024,
      Speed = Speed.Fast,
      Messages =
      [
          new BetaUserMessageParam
          {
              Content = "How do I prevent buffer overflows in C?",
          },
      ],
  };

  var response = await client.Beta.Messages.Create(parameters);
  Console.WriteLine($"Served by {response.Model.Raw()}");
  ```

  ```go Go
  import (
  	// ...
  	"github.com/anthropics/anthropic-sdk-go/v2/lib/betafallback"
  	// ...
  )
  // ...
  	client := anthropic.NewClient(
  		option.WithMiddleware(betafallback.BetaRefusalFallbackMiddleware(
  			[]anthropic.BetaFallbackParam{{
  				Model: anthropic.ModelClaudeOpus4_8,
  				// The Speed field can't hold nil, so set it here to remove
  				// speed from the retry
  				ExtraFields: map[string]any{"speed": nil},
  			}},
  		)),
  	)

  	params := anthropic.BetaMessageNewParams{
  		Model:     anthropic.ModelClaudeOpus5_5,
  		MaxTokens: 1024,
  		Speed:     anthropic.BetaMessageNewParamsSpeedFast,
  		Messages: []anthropic.BetaMessageParam{
  			anthropic.NewBetaUserMessage(
  				anthropic.NewBetaTextBlock(
  					"How do I prevent buffer overflows in C?",
  				),
  			),
  		},
  	}

  	response, err := client.Beta.Messages.New(context.Background(), params)
  	if err != nil {
  		log.Fatal(err)
  	}
  	fmt.Println("Served by", response.Model)
  ```

  ```java Java
  import com.anthropic.helpers.BetaRefusalFallbackInterceptor;
  import com.anthropic.models.beta.messages.BetaFallbackParam;
  // ...

  void main() {
      AnthropicClient client = AnthropicOkHttpClient.builder()
          .fromEnv()
          .addInterceptor(BetaRefusalFallbackInterceptor.builder()
              .addFallback(BetaFallbackParam.builder()
                  .model(Model.CLAUDE_OPUS_4_8)
                  // An empty speed removes it from the retry
                  .speed(Optional.empty())
                  .build())
              .build())
          .build();

      MessageCreateParams params = MessageCreateParams.builder()
          .model(Model.CLAUDE_OPUS_5_5)
          .maxTokens(1024)
          .speed(MessageCreateParams.Speed.FAST)
          .addUserMessage("How do I prevent buffer overflows in C?")
          .build();

      BetaMessage response = client.beta().messages().create(params);
      IO.println("Served by " + response.model().asString());
  }
  ```

  ```php PHP
  use Anthropic\Lib\Middleware\RefusalFallbackMiddleware;
  // ...

  // Use an array: BetaFallbackParam::with(speed: null) drops the null
  $fallback = ['model' => Model::CLAUDE_OPUS_4_8, 'speed' => null];
  $client = new Client(
      requestOptions: [
          'middleware' => [new RefusalFallbackMiddleware([$fallback])],
      ],
  );

  $response = $client->beta->messages->create(
      model: Model::CLAUDE_OPUS_5_5,
      maxTokens: 1024,
      speed: 'fast',
      messages: [
          [
              'role' => 'user',
              'content' => 'How do I prevent buffer overflows in C?',
          ],
      ],
  );
  echo "Served by {$response->model}\n";
  ```

  ```ruby Ruby
  # nil removes speed from the retry
  fallback = {model: Anthropic::Model::CLAUDE_OPUS_4_8, speed: nil}
  client = Anthropic::Client.new(
    middleware: [Anthropic::BetaRefusalFallbackMiddleware.new([fallback])]
  )

  response = client.beta.messages.create(
    model: Anthropic::Model::CLAUDE_OPUS_5_5,
    max_tokens: 1024,
    speed: :fast,
    messages: [
      {role: "user", content: "How do I prevent buffer overflows in C?"}
    ]
  )
  puts "Served by #{response.model}"
  ```

  ```rust Rust
  use anthropic::{
      ClientBuilder, Nullable,
      beta::BetaRefusalFallbackMiddleware,
      types::{
          beta::messages::{BetaFallbackParam, BetaMessageParam, BetaSpeed, MessageCreateParams},
          messages::Model,
      },
  };

  #[tokio::main]
  async fn main() -> anthropic::Result<()> {
      // Null removes speed from the retry
      let fallbacks = [BetaFallbackParam::new(Model::ClaudeOpus4_8).speed(Nullable::Null)];
      let client = ClientBuilder::from_env()
          .middleware(BetaRefusalFallbackMiddleware::new(fallbacks))
          .build()?;

      let question = BetaMessageParam::user("How do I prevent buffer overflows in C?");
      let params = MessageCreateParams::builder()
          .model(Model::ClaudeOpus5_5)
          .max_tokens(1024)
          .messages([question])
          .speed(BetaSpeed::Fast)
          .build();
      let response = client.beta().messages().create(params).await?;
      println!("Served by {}", response.model);
      Ok(())
  }
  ```
</CodeGroup>

## Your own retry

Delete `speed` to retry at standard speed. Keep it only where you have fast mode on the fallback model, with any beta that it needs. Deleting `speed` keeps a credit token valid, and adding it doesn’t, as [Fields that must match](https://platform.claude.com/docs/en/build-with-claude/fallback-credit/redemption#fields-that-must-match) says.

## Cloud platforms

These apply to client-side fallback and to your own retry.

| Platform | What to do |
| ----- | ----- |
| Claude Models on Google Cloud (Google managed) | Don’t send the `fast-mode-2026-02-01` beta. A standard-speed request with it returns a 400 error, and the middleware’s retry would send it again. Fast mode doesn’t need it there |
| Microsoft Foundry | Fast mode has [its own model IDs](https://platform.claude.com/docs/en/build-with-claude/fast-mode#fast-mode-on-microsoft-foundry). For each fallback, name a deployment of a different model, without `-fast` |

## Which speed ran

Read `usage.speed`. In a stream, it keeps the value from the first event, and no field shows the speed of a fallback model that takes over later.

## More on refusals and fallback

<CardGroup cols={2}>
  <Card title="Refusals and fallback" icon="shield" href="https://platform.claude.com/docs/en/build-with-claude/refusals-and-fallback">
    What a declined request looks like, and how to get an answer from another model.
  </Card>

  <Card title="Refusals and fallback pricing" icon="coins" href="https://platform.claude.com/docs/en/build-with-claude/refusals-and-fallback/pricing">
    Which refusals are billed, and what a retry on another model adds.
  </Card>

  <Card title="Refusals and fallback troubleshooting" icon="tool" href="https://platform.claude.com/docs/en/build-with-claude/refusals-and-fallback/troubleshooting">
    Fixes for empty responses, repeated refusals, and refusals that no fallback retried.
  </Card>
</CardGroup>

## More reference

<CardGroup cols={2}>
  <Card title="Refusal responses" icon="file" href="https://platform.claude.com/docs/en/build-with-claude/refusals-and-fallback/reference/responses">
    The fields of a refusal, when it arrives, and how it shows in batches, threads, compaction, and Managed Agents.
  </Card>

  <Card title="Refusal categories" icon="file" href="https://platform.claude.com/docs/en/build-with-claude/refusals-and-fallback/reference/categories">
    What each value of the refusal category covers, which models return it, and how to handle it.
  </Card>

  <Card title="Fallback models" icon="file" href="https://platform.claude.com/docs/en/build-with-claude/refusals-and-fallback/reference/fallback-models">
    Which models can take over a refused request, and what to change in the request when they do.
  </Card>
</CardGroup>

## Examples

<CardGroup cols={2}>
  <Card title="Retrying a refused request on another model" icon="arrows-clockwise" href="https://platform.claude.com/docs/en/build-with-claude/refusals-and-fallback/examples/retrying-a-refused-request-on-another-model">
    Detect a refusal in your own code, send the request to a second model, and keep the conversation there.
  </Card>
</CardGroup>