---
title: Refusal categories
url: https://platform.claude.com/docs/en/build-with-claude/refusals-and-fallback/reference/categories
description: What each value of the refusal category covers, which models return it, and how to handle it.
featureMetadata:
  supportedModels:
    - claude-fable-5-2
    - claude-mythos-5-2
    - claude-fable-5-1
    - claude-mythos-5-1
    - claude-fable-5
    - claude-mythos-5
    - claude-opus-5-6
    - claude-opus-5-5
    - claude-opus-5
    - claude-sonnet-5-6
    - claude-sonnet-5-5
    - claude-haiku-5-5
  supportedPlatforms:
    Claude API: stable
    Amazon Bedrock: stable
    Amazon Bedrock (bedrock-runtime): stable
    Claude Platform on AWS: stable
    Claude Models on Google Cloud (Anthropic managed): stable
    Claude Models on Google Cloud (Google managed): stable
    Microsoft Foundry: stable
---

## Values

(See `refusal_stop_details.category` on `messages` in [the API reference](https://platform.claude.com/docs/en/api/messages#refusal_stop_details.category).)

The same values appear in `trigger.category` on a `fallback` block and in `stop_details.category` on a Managed Agents idle event. More values can be added.

## Handling by category

| Category | For a benign request |
| ----- | ----- |
| `cyber`, `cryptanalysis`, `bio`, `frontier_llm` | Retry on a fallback model |
| `general_harms` | Rephrase the request. No fallback model is recommended |
| `reasoning_extraction` | [Change the prompt](https://platform.claude.com/docs/en/build-with-claude/refusals-and-fallback/reference/categories#reasoning-extraction). No fallback model is recommended |
| `null` | Retry on a fallback model and show your own message |

With [server-side fallback](https://platform.claude.com/docs/en/build-with-claude/refusals-and-fallback/server-side-fallback), you can still get a refusal, such as in these cases:

* The `general_harms` and `reasoning_extraction` categories are excluded from server-side fallback. The API never retries them, even when you name fallback models.
* Anthropic can also exclude other categories for a specific model.
* With `fallbacks: "default"`, a category that isn’t excluded can still lack a recommended model. It stays refused, as [Default routing](https://platform.claude.com/docs/en/build-with-claude/refusals-and-fallback/server-side-fallback/requests#default-routing) describes.
* A fallback model has its own safeguards and can decline too.

[Refusals and fallback pricing](https://platform.claude.com/docs/en/build-with-claude/refusals-and-fallback/pricing#rates) lists which categories are billed.

## Categories by model

Each model has its own safeguards. Handle every value, including ones that you haven’t seen from your model.

| Model | Categories |
| ----- | ----- |
| Claude Fable 5.2 | All six |
| Claude Opus 5.6 | `cyber`, `cryptanalysis`, `bio`, `frontier_llm`, and `reasoning_extraction`, among others |
| Claude Opus 5.5 | `cyber`, `cryptanalysis`, `bio`, and `reasoning_extraction`, among others |
| Claude Opus 5 | Fewer than Claude Opus 5.5 |
| Claude Sonnet 5.6 | All six |
| Claude Sonnet 5.5, Claude Haiku 5.5 | All but `cryptanalysis` |

Claude Opus 5.6 might decline some biology requests that Claude Opus 5.5 answers, and it declines more requests about specific aspects of LLM development, such as pretraining research. [Handle safeguard refusals](https://platform.claude.com/docs/en/build-with-claude/prompt-engineering/prompting-claude-opus-5-6#safeguard-refusals) in Prompting Claude Opus 5.6 has the areas.

Claude Sonnet 5.6 can decline more biology requests than Claude Sonnet 5.5 does.

## Security and life sciences work

Finding vulnerabilities in source code is allowed, and high-risk dual-use cybersecurity work isn’t. You can still ask everyday health and educational questions, but on Claude Opus 5.6, the safeguards might flag harmless ones. If refusals block your organization’s legitimate work, apply to the program for that category.

| Category | Program |
| ----- | ----- |
| `cyber` | [Cyber Verification Program](https://support.claude.com/en/articles/14604842) |
| `bio` | [Life Sciences Verification Program](https://www.anthropic.com/news/life-sciences-verification-program) |

The Life Sciences Verification Program is not available on [cloud platforms](https://platform.claude.com/docs/en/api/overview#claude-api-vs-cloud-platforms).

## Cryptography research

On Claude Fable 5.2, Claude Mythos 5.2, and Claude Opus 5.5, a refusal for research aimed at breaking widely used cryptography can have the `cryptanalysis` category. Benign math and cybersecurity work can also trigger it. The safeguard isn’t meant to decline using cryptography in software. The Cyber Verification Program doesn’t lift these refusals.

Claude Opus 5.6 and Claude Sonnet 5.6 can also refuse research aimed at breaking widely used cryptography. The Cyber Verification Program doesn’t lift these refusals.

## Math research refusals

Claude Opus 5.6 and Claude Sonnet 5.6 can refuse research in cryptography, math, and theoretical computer science that might indirectly help break deployed cryptography. This includes some benign research that seems unrelated to cryptography. What to expect depends on the field:

* **Often refused:** Research in cryptography, number theory, complexity theory, and quantum algorithms
* **Sometimes refused:** Research in fields such as algebraic geometry and combinatorics, and possibly others that modern cryptography relies on
* **Should work as usual:** Math coursework, applied math, and routine cryptography engineering

Math research refusals have the `cryptanalysis` category. You can [retry them on another model](https://platform.claude.com/docs/en/build-with-claude/refusals-and-fallback#picking-a-fallback-approach). Claude Opus 5.5 and Claude Sonnet 5.5 refuse less of this research. With [`fallbacks: "default"`](https://platform.claude.com/docs/en/build-with-claude/refusals-and-fallback/server-side-fallback/requests#default-routing), this category routes from Claude Opus 5.6 to Claude Opus 5.5 and from Claude Sonnet 5.6 to Claude Sonnet 5.5.

## Reasoning extraction

A `reasoning_extraction` refusal usually comes from a prompt that asks Claude to put its thinking or reasoning in the output, word for word or in a fixed format:

* A `<thinking>`, `<reasoning>`, or scratchpad section that Claude fills in before it answers
* A `reasoning`, `thinking`, or `trace` field in JSON output or in a tool input
* Claude’s private notes, or a running log of its reasoning
* Reasoning asked for verbatim or in full

The wording can be in a system prompt, a Skill, or a tool description. Earlier assistant turns and examples that show reasoning in tags might also trigger it.

| To get | Ask for |
| ----- | ----- |
| Why Claude gave an answer | A short explanation or the evidence behind the result |
| What Claude did | A summary of the actions that it took |
| A view of the reasoning | Adaptive thinking with `thinking: {"type": "adaptive", "display": "summarized"}`, then read the [thinking blocks](https://platform.claude.com/docs/en/build-with-claude/thinking/reference/blocks) |

These models might return the category:

* Claude Fable 5.2, Claude Fable 5.1, and Claude Fable 5
* Claude Mythos 5.2, Claude Mythos 5.1, and Claude Mythos 5
* Claude Opus 5.6, Claude Opus 5.5, and Claude Opus 5
* Claude Sonnet 5.6 and Claude Sonnet 5.5
* Claude Haiku 5.5

If a reworded request is still declined, [contact support](https://support.claude.com/en/articles/9015913-how-to-get-support) and include the [request ID](https://platform.claude.com/docs/en/api/errors#request-id).

## More on refusals and fallback

<CardGroup cols={2}>
  <Card title="Refusals and fallback" icon="shield" href="https://platform.claude.com/docs/en/build-with-claude/refusals-and-fallback">
    What a declined request looks like, and how to get an answer from another model.
  </Card>

  <Card title="Refusals and fallback pricing" icon="coins" href="https://platform.claude.com/docs/en/build-with-claude/refusals-and-fallback/pricing">
    Which refusals are billed, and what a retry on another model adds.
  </Card>

  <Card title="Refusals and fallback troubleshooting" icon="tool" href="https://platform.claude.com/docs/en/build-with-claude/refusals-and-fallback/troubleshooting">
    Fixes for empty responses, repeated refusals, and refusals that no fallback retried.
  </Card>
</CardGroup>

## More reference

<CardGroup cols={2}>
  <Card title="Refusal responses" icon="file" href="https://platform.claude.com/docs/en/build-with-claude/refusals-and-fallback/reference/responses">
    The fields of a refusal, when it arrives, and how it shows in batches, threads, compaction, and Managed Agents.
  </Card>

  <Card title="Fallback models" icon="file" href="https://platform.claude.com/docs/en/build-with-claude/refusals-and-fallback/reference/fallback-models">
    Which models can take over a refused request, and what to change in the request when they do.
  </Card>

  <Card title="Fallback with fast mode" icon="file" href="https://platform.claude.com/docs/en/build-with-claude/refusals-and-fallback/reference/fast-mode">
    Which speed a fallback attempt runs at, and what to set for each way of falling back.
  </Card>
</CardGroup>

## Examples

<CardGroup cols={2}>
  <Card title="Retrying a refused request on another model" icon="arrows-clockwise" href="https://platform.claude.com/docs/en/build-with-claude/refusals-and-fallback/examples/retrying-a-refused-request-on-another-model">
    Detect a refusal in your own code, send the request to a second model, and keep the conversation there.
  </Card>
</CardGroup>