---
title: Refusal responses
url: https://platform.claude.com/docs/en/build-with-claude/refusals-and-fallback/reference/responses
description: The fields of a refusal, when it arrives, and how it shows in batches, threads, compaction, and Managed Agents.
featureMetadata:
  supportedModels:
    - claude-fable-5-2
    - claude-mythos-5-2
    - claude-fable-5-1
    - claude-mythos-5-1
    - claude-fable-5
    - claude-mythos-5
    - claude-opus-5-6
    - claude-opus-5-5
    - claude-opus-5
    - claude-sonnet-5-6
    - claude-sonnet-5-5
    - claude-haiku-5-5
  supportedPlatforms:
    Claude API: stable
    Amazon Bedrock: stable
    Amazon Bedrock (bedrock-runtime): stable
    Claude Platform on AWS: stable
    Claude Models on Google Cloud (Anthropic managed): stable
    Claude Models on Google Cloud (Google managed): stable
    Microsoft Foundry: stable
---

## Stop details

A refusal is a 200 response with `stop_reason: "refusal"`.

(See `refusal_stop_details.category` on `messages` in [the API reference](https://platform.claude.com/docs/en/api/messages#refusal_stop_details.category).)

(See `refusal_stop_details.explanation` on `messages` in [the API reference](https://platform.claude.com/docs/en/api/messages#refusal_stop_details.explanation).)

(See `beta_refusal_stop_details.recommended_model` on `beta/messages` in [the API reference](https://platform.claude.com/docs/en/api/beta/messages#beta_refusal_stop_details.recommended_model).)

* To detect a refusal, check `stop_reason`, not `content`, `category`, or `explanation`.
* `category` and `explanation` are both `null` when the refusal maps to no named category. That’s a final value, not a placeholder.
* `explanation` is for display. Don’t parse it.
* `category` is for your code. Accept values that you don’t recognize. [Refusal categories](https://platform.claude.com/docs/en/build-with-claude/refusals-and-fallback/reference/categories) says how to handle each.
* `stop_details` is `null` for every other stop reason.
* `fallback_credit_token` and `fallback_has_prefill_claim` are present with one of the [fallback credit betas](https://platform.claude.com/docs/en/build-with-claude/fallback-credit/redemption#betas).
* `recommended_model` is present only on requests that set `fallbacks`. It’s a hint, and the request might not be valid for that model.

With [Resumable Messages](https://platform.claude.com/docs/en/build-with-claude/resumption) turned on, every response has `stop_details`, and its `type` repeats `stop_reason`. [Resumable Messages responses and streams](https://platform.claude.com/docs/en/build-with-claude/resumption-responses#stop-reasons) has the fields.

## When a refusal arrives

| Arrives | `content` | What to do with it |
| ----- | ----- | ----- |
| Before any output | Empty | Nothing to keep |
| Partway through | The blocks produced before the refusal | Discard them. They’re incomplete |

* Don’t run a tool call from a refused response. A refusal can come after a complete `tool_use` block, and it then replaces `stop_reason: "tool_use"`.
* In a stream, `stop_reason` and `stop_details` arrive in the `delta` of the `message_delta` event.
* A refused request counts against rate limits in both cases. [Refusals and fallback pricing](https://platform.claude.com/docs/en/build-with-claude/refusals-and-fallback/pricing) says which ones are billed.

## Kinds of decline

| Kind | Response | Triggers fallback |
| ----- | ----- | ----- |
| A safety classifier declines | 200, with `stop_reason: "refusal"` | Yes |
| Claude declines in its own words | 200, with ordinary text | No |
| Input or copyright validation rejects the request | 400 error | No |
| Rate limit, overload, or server error | 429, 529, or 500 error | No |

Server-side fallback doesn’t retry a classifier’s refusal in an [excluded category](https://platform.claude.com/docs/en/build-with-claude/refusals-and-fallback/reference/categories#handling-by-category).

## Continuing after a refusal

Sending the same request to the same model usually returns another refusal. So does adding turns to a conversation that still holds the declined turn. Do one of these:

* Remove the turn that was declined, rephrase it, or clear the history.
* Send the request to one of the [fallback models](https://platform.claude.com/docs/en/build-with-claude/refusals-and-fallback/reference/fallback-models) and keep the conversation on the model that answered.

A `general_harms` or `reasoning_extraction` refusal takes the first option only. Budget retries for each request, because one user turn can produce several refusals, such as from an agent and its subagents.

## Batch requests

* A refused request has `result.type: "succeeded"`, and its message has `stop_reason: "refusal"` and the same `stop_details` object.
* Batches don’t take `fallbacks`. With a `server-side-fallback` beta, creating the batch fails with a 400 error that names the request. Without one, that request comes back as an errored result.

[Fallback credit redemption](https://platform.claude.com/docs/en/build-with-claude/fallback-credit/redemption#when-a-refusal-has-a-token) covers credit tokens, and [Retrying refused batch requests](https://platform.claude.com/docs/en/build-with-claude/refusals-and-fallback/examples/retrying-refused-batch-requests) shows the retry.

## Message threads

Start another thread after a refusal. The SDK’s thread helper does this for you. [Message threads](https://platform.claude.com/docs/en/build-with-claude/message-threads#after-a-refusal) has the rules, the exception for a declined summary, and server-side fallback in a thread.

## Compaction

Safeguards apply to the call that writes a summary. When they decline it, `stop_reason` is `refusal` and there’s no summary, so keep the original messages. With [threshold compaction](https://platform.claude.com/docs/en/build-with-claude/compaction-threshold), the response has a `compaction` block whose `content` is `null`. No fallback runs for a declined summary.

## Structured outputs

A refusal takes precedence over the schema, so the output might not match it. Check `stop_reason` before you parse. A schema field that asks for Claude’s reasoning can lead to a refusal for [reasoning extraction](https://platform.claude.com/docs/en/build-with-claude/refusals-and-fallback/reference/categories#reasoning-extraction).

## Managed Agents

A refusal ends the turn, and the session goes idle. The [`session.status_idle` event](https://platform.claude.com/docs/en/api/beta/sessions/events/stream) reports it.

(See `beta_managed_agents_session_refusal` on `beta/sessions/events` in [the API reference](https://platform.claude.com/docs/en/api/beta/sessions/events#beta_managed_agents_session_refusal).)

(See `beta_managed_agents_session_refusal_stop_details` on `beta/sessions/events` in [the API reference](https://platform.claude.com/docs/en/api/beta/sessions/events#beta_managed_agents_session_refusal_stop_details).)

* Treat the turn as refused when `stop_reason.type` or `stop_details.type` is `refusal`. Either one can be the only sign.
* `stop_details` is `null` on every turn that wasn’t refused.
* On self-hosted Claude Managed Agents, your server can request a fallback model for you, as [Model fallback](https://platform.claude.com/docs/en/managed-agents/self-hosted/inference-provider/feature-support#model-fallback) describes.
* With async tools, later idle events can repeat a refusal. [Script and thread rules for async tools](https://platform.claude.com/docs/en/managed-agents/async-tools-rules) has those rules.

## More on refusals and fallback

<CardGroup cols={2}>
  <Card title="Refusals and fallback" icon="shield" href="https://platform.claude.com/docs/en/build-with-claude/refusals-and-fallback">
    What a declined request looks like, and how to get an answer from another model.
  </Card>

  <Card title="Refusals and fallback pricing" icon="coins" href="https://platform.claude.com/docs/en/build-with-claude/refusals-and-fallback/pricing">
    Which refusals are billed, and what a retry on another model adds.
  </Card>

  <Card title="Refusals and fallback troubleshooting" icon="tool" href="https://platform.claude.com/docs/en/build-with-claude/refusals-and-fallback/troubleshooting">
    Fixes for empty responses, repeated refusals, and refusals that no fallback retried.
  </Card>
</CardGroup>

## More reference

<CardGroup cols={2}>
  <Card title="Refusal categories" icon="file" href="https://platform.claude.com/docs/en/build-with-claude/refusals-and-fallback/reference/categories">
    What each value of the refusal category covers, which models return it, and how to handle it.
  </Card>

  <Card title="Fallback models" icon="file" href="https://platform.claude.com/docs/en/build-with-claude/refusals-and-fallback/reference/fallback-models">
    Which models can take over a refused request, and what to change in the request when they do.
  </Card>

  <Card title="Fallback with fast mode" icon="file" href="https://platform.claude.com/docs/en/build-with-claude/refusals-and-fallback/reference/fast-mode">
    Which speed a fallback attempt runs at, and what to set for each way of falling back.
  </Card>
</CardGroup>

## Examples

<CardGroup cols={2}>
  <Card title="Retrying a refused request on another model" icon="arrows-clockwise" href="https://platform.claude.com/docs/en/build-with-claude/refusals-and-fallback/examples/retrying-a-refused-request-on-another-model">
    Detect a refusal in your own code, send the request to a second model, and keep the conversation there.
  </Card>
</CardGroup>