---
title: Refusals and fallback reference
url: https://platform.claude.com/docs/en/build-with-claude/refusals-and-fallback/reference
description: Look up the fields, rules, and limits of refusals, fallback, and fallback credit.
---

For what refusals and fallback are and how to handle them, see [Refusals and fallback](https://platform.claude.com/docs/en/build-with-claude/refusals-and-fallback).

<CardGroup cols={2}>
  <Card title="Refusal responses" icon="file" href="https://platform.claude.com/docs/en/build-with-claude/refusals-and-fallback/reference/responses">
    The fields of a refusal, when it arrives, and how it shows in batches, threads, compaction, and Managed Agents.
  </Card>

  <Card title="Refusal categories" icon="file" href="https://platform.claude.com/docs/en/build-with-claude/refusals-and-fallback/reference/categories">
    What each value of the refusal category covers, which models return it, and how to handle it.
  </Card>

  <Card title="Fallback models" icon="file" href="https://platform.claude.com/docs/en/build-with-claude/refusals-and-fallback/reference/fallback-models">
    Which models can take over a refused request, and what to change in the request when they do.
  </Card>

  <Card title="Fallback with fast mode" icon="file" href="https://platform.claude.com/docs/en/build-with-claude/refusals-and-fallback/reference/fast-mode">
    Which speed a fallback attempt runs at, and what to set for each way of falling back.
  </Card>

  <Card title="Server-side fallback requests" icon="file" href="https://platform.claude.com/docs/en/build-with-claude/refusals-and-fallback/server-side-fallback/requests">
    The rules for the fallbacks field, how each attempt’s settings resolve, and how it works with other features.
  </Card>

  <Card title="Server-side fallback responses" icon="file" href="https://platform.claude.com/docs/en/build-with-claude/refusals-and-fallback/server-side-fallback/responses">
    What a response holds after a fallback, with and without streaming, and what to send back on the next turn.
  </Card>

  <Card title="Client-side fallback reference" icon="file" href="https://platform.claude.com/docs/en/build-with-claude/refusals-and-fallback/client-side-fallback/reference">
    The middleware’s names and options in each SDK, its retry rules, and how it differs by language.
  </Card>

  <Card title="Fallback credit redemption" icon="file" href="https://platform.claude.com/docs/en/build-with-claude/fallback-credit/redemption">
    When a refusal has a credit token, what a retry must match, and how each mode and platform handles it.
  </Card>
</CardGroup>