---
title: Server-side fallback requests
url: https://platform.claude.com/docs/en/build-with-claude/refusals-and-fallback/server-side-fallback/requests
description: The rules for the fallbacks field, how each attempt's settings resolve, and how it works with other features.
featureMetadata:
  status: beta
  betaHeader: server-side-fallback-2026-07-01
  supportedModels:
    - claude-fable-5-2
    - claude-mythos-5-2
    - claude-fable-5-1
    - claude-mythos-5-1
    - claude-fable-5
    - claude-opus-5-6
    - claude-opus-5-5
    - claude-opus-5
    - claude-sonnet-5-6
    - claude-sonnet-5-5
  supportedPlatforms:
    Claude API: beta
    Claude Models on Google Cloud (Anthropic managed): beta
---

## The `fallbacks` field

(See `create.fallbacks` on `beta/messages/create` in [the API reference](https://platform.claude.com/docs/en/api/beta/messages/create#create.fallbacks).)

Only a refusal from a safety classifier triggers a fallback. The beta alone changes nothing: a request without `fallbacks` doesn’t fall back.

## Default routing

With `"default"`, the refusal’s category selects the model. Anthropic sets the routing for each model and can change it.

* The routing is one level deep. If the selected model declines too, its refusal is the response.
* If a category has no recommended model or [is excluded from server-side fallback](https://platform.claude.com/docs/en/build-with-claude/refusals-and-fallback/reference/categories#handling-by-category), the refusal stands.
* A model that you can’t access is dropped with no error. If that leaves no model for the category, the refusal stands.
* On a model with no fallback models, the request runs on that model alone.
* No entry exists to set, so name your models to control their settings.

## Lists

| Limit | Value | At the limit |
| ----- | ----- | ----- |
| Entries | 1–3 | 400 error |
| Attempts for each entry | 1 | The next entry runs |

* Entries run in order. Each must differ from the requested model and from the other entries, after aliases resolve.
* Each must be one of the requested model’s [permitted fallback models](https://platform.claude.com/docs/en/build-with-claude/refusals-and-fallback/reference/fallback-models#permitted-fallback-models).
* An entry takes `model`, `max_tokens`, `thinking`, `output_config`, and `speed`. Any other key returns a 400 error.
* The API validates the request against every named model before the first one runs. The request must be valid as a direct request to each, after the settings resolve. The API can also accept a schema that it can’t enforce on a fallback model. Then, no attempt runs on that model or on later entries, and you receive the refusal. See [Structured outputs and strict tool use](https://platform.claude.com/docs/en/build-with-claude/refusals-and-fallback/server-side-fallback/responses#structured-outputs-and-strict-tool-use).
* If the requested model or a fallback model refuses with an [excluded category](https://platform.claude.com/docs/en/build-with-claude/refusals-and-fallback/reference/categories#handling-by-category), the API returns that refusal and tries no more models.
* `fallbacks` covers one request. It doesn’t carry over to model calls that your tools make.

## Settings for each attempt

Each attempt starts from the original request, plus its own entry. Attempts never inherit from each other. `messages`, `system`, `tools`, `tool_choice`, and the other fields carry over unchanged.

With the `server-side-fallback-2026-07-01` beta, `output_config.effort`, `output_config.task_budget`, `thinking`, and `speed` resolve in this order:

1. The entry’s own value.
2. The request’s value, if the fallback model supports it.
3. The fallback model’s default, with no error.

The rows of the [`fallbacks` field](https://platform.claude.com/docs/en/build-with-claude/refusals-and-fallback/server-side-fallback/requests#the-fallbacks-field) give the test for each setting.

* `null` on an entry skips step 2, so the attempt gets the model’s default.
* Each attempt’s `max_tokens` limits only its own output, so a stream’s total can be higher.
* A client library that sends unset fields as `null` clears these settings on every entry. The SDK leaves unset fields out.
* An entry’s `thinking` can’t have the type `between_tools`.
* When a Claude Sonnet 5.5 request with `between_tools` falls back to Claude Sonnet 5, the attempt runs with `thinking: {"type": "disabled"}` and returns no thinking text.
* An invalid value on a supported field still returns a 400 error, such as an entry’s `speed: "fast"` on a model with no fast mode.
* The response doesn’t report what an attempt resolved to, apart from `usage.speed`. [Fallback with fast mode](https://platform.claude.com/docs/en/build-with-claude/refusals-and-fallback/reference/fast-mode) covers speed.

## Betas

|  | `server-side-fallback-2026-07-01` | `server-side-fallback-2026-06-01` |
| ----- | ----- | ----- |
| `"default"` | Accepted | 400 error |
| List | Accepted | Accepted |
| Unsupported `thinking`, effort, or task budget | Falls to the model’s default | 400 error. Set the whole field on the entry |
| Unsupported `speed: "fast"` from the request | Standard speed | Standard speed |
| `output_config` on an entry | Combines field by field | Replaces the whole object |
| `null` on an entry | Unsets the value. For `max_tokens`, counts as not set | Counts as not set |

With any other `server-side-fallback` beta, `fallbacks` returns a 400 error. Both are also [fallback credit betas](https://platform.claude.com/docs/en/build-with-claude/fallback-credit/redemption#betas), so a refusal has the token fields.

## Other features

| Feature | With `fallbacks` |
| ----- | ----- |
| [Batch processing](https://platform.claude.com/docs/en/build-with-claude/batch-processing) | Not accepted |
| [Fallback credit](https://platform.claude.com/docs/en/build-with-claude/fallback-credit) token | Not accepted in the same request. A refusal can still return a token |
| [Client-side fallback](https://platform.claude.com/docs/en/build-with-claude/refusals-and-fallback/client-side-fallback) | The SDK raises an error. Use a client with no middleware |
| [Prompt caching](https://platform.claude.com/docs/en/build-with-claude/prompt-caching) | Caches belong to one model, so the fallback model doesn’t read the first model’s cache |
| [Server tools](https://platform.claude.com/docs/en/agents-and-tools/tool-use/server-tools), [MCP connector](https://platform.claude.com/docs/en/agents-and-tools/mcp-connector), [advisor tool](https://platform.claude.com/docs/en/agents-and-tools/tool-use/advisor-tool) | Carried over. The fallback model can call them |
| [Forced tool use](https://platform.claude.com/docs/en/agents-and-tools/tool-use/define-tools#forcing-tool-use) | Each listed model must accept it |
| [Async tools](https://platform.claude.com/docs/en/agents-and-tools/tool-use/async-tools-with-other-features#fallback-models) | Each listed model must support them. Default routing skips models that don’t |
| [Mid-conversation changes](https://platform.claude.com/docs/en/build-with-claude/mid-conversation-system-messages#feature-availability) | Each listed model must support `system` messages. Claude Sonnet 5 doesn’t |
| [Per-message effort](https://platform.claude.com/docs/en/build-with-claude/effort-per-message) | Claude Opus 4.8 ignores it, with no error. It’s a `system` message, so the rule for mid-conversation changes applies |
| [Structured outputs](https://platform.claude.com/docs/en/build-with-claude/structured-outputs) | The format carries over. With `server-side-fallback-2026-07-01`, a `null` `output_config` or `format` on an entry clears it. With `server-side-fallback-2026-06-01`, an entry’s `output_config` with no `format` clears it. After a refusal partway through a stream, unfinished JSON can come before the `fallback` block, so read the last `text` block. A request with a schema might get no fallback. See [Structured outputs and strict tool use](https://platform.claude.com/docs/en/build-with-claude/refusals-and-fallback/server-side-fallback/responses#structured-outputs-and-strict-tool-use) |
| [Tool runner](https://platform.claude.com/docs/en/agents-and-tools/tool-use/tool-runner) | Works without streaming. A stream can fail after a fallback |
| [Message threads](https://platform.claude.com/docs/en/build-with-claude/message-threads#fallbacks) | Send `fallbacks` on every request of a thread or on none. A turn that a fallback model wrote isn’t stored. The API might skip a fallback model |
| [Compaction](https://platform.claude.com/docs/en/build-with-claude/compaction), [context editing](https://platform.claude.com/docs/en/build-with-claude/context-editing) | Carried over. A declined summary doesn’t fall back |
| [Preserved thinking](https://platform.claude.com/docs/en/build-with-claude/preserved-thinking) | The fallback model answers without the [thinking blocks](https://platform.claude.com/docs/en/build-with-claude/refusals-and-fallback/reference/fallback-models#thinking-blocks) that it can’t read |
| Images with `"oversized_image": "error"` | Checked up front against every listed model, and the error’s target size fits all of them. Default routing drops a model that would [resize the image](https://platform.claude.com/docs/en/build-with-claude/vision-coordinates#oversized-image-error) |
| [Token counting](https://platform.claude.com/docs/en/build-with-claude/token-counting) | Not accepted. Count with each model’s ID |
| [Service tiers](https://platform.claude.com/docs/en/api/service-tiers) | Each attempt uses the request’s `service_tier` |
| [Images from MCP tools](https://platform.claude.com/docs/en/agents-and-tools/mcp-connector#handle-images-that-the-api-leaves-out) | Left out after a fallback model takes over, with no error |
| [Resumable Messages](https://platform.claude.com/docs/en/build-with-claude/resumption-refusals#server-side-fallback) | The fallback model starts the interrupted text again. No fallback runs on a request that resumes after `max_tokens` or the server timeout |

## More on server-side fallback

<CardGroup cols={2}>
  <Card title="Server-side fallback" icon="arrows-clockwise" href="https://platform.claude.com/docs/en/build-with-claude/refusals-and-fallback/server-side-fallback">
    Have the API retry a refused request on another model and return one response.
  </Card>

  <Card title="Server-side fallback pricing" icon="coins" href="https://platform.claude.com/docs/en/build-with-claude/refusals-and-fallback/server-side-fallback/pricing">
    How each attempt of a request is billed, and where the response reports it.
  </Card>

  <Card title="Server-side fallback troubleshooting" icon="tool" href="https://platform.claude.com/docs/en/build-with-claude/refusals-and-fallback/server-side-fallback/troubleshooting">
    Fixes for requests that didn’t fall back, responses from an unexpected model, and errors on the fallbacks field.
  </Card>
</CardGroup>

## More reference

<CardGroup cols={2}>
  <Card title="Server-side fallback responses" icon="file" href="https://platform.claude.com/docs/en/build-with-claude/refusals-and-fallback/server-side-fallback/responses">
    What a response holds after a fallback, with and without streaming, and what to send back on the next turn.
  </Card>
</CardGroup>

## Examples

<CardGroup cols={2}>
  <Card title="Streaming a response with server-side fallback" icon="lightning" href="https://platform.claude.com/docs/en/build-with-claude/refusals-and-fallback/examples/streaming-a-response-with-server-side-fallback">
    Show text as it streams, mark the point where another model takes over, and find the model that answered.
  </Card>
</CardGroup>