---
title: Server-side fallback responses
url: https://platform.claude.com/docs/en/build-with-claude/refusals-and-fallback/server-side-fallback/responses
description: What a response holds after a fallback, with and without streaming, and what to send back on the next turn.
featureMetadata:
  status: beta
  betaHeader: server-side-fallback-2026-07-01
  supportedModels:
    - claude-fable-5-2
    - claude-mythos-5-2
    - claude-fable-5-1
    - claude-mythos-5-1
    - claude-fable-5
    - claude-opus-5-6
    - claude-opus-5-5
    - claude-opus-5
    - claude-sonnet-5-6
    - claude-sonnet-5-5
  supportedPlatforms:
    Claude API: beta
    Claude Models on Google Cloud (Anthropic managed): beta
---

If the request enables Resumable Messages, different rules decide which blocks stay in `content`. See [Server-side fallback rules](https://platform.claude.com/docs/en/build-with-claude/resumption-refusals#server-side-fallback) in Refusals and fallback with Resumable Messages.

## Which model answered

The top-level `model` names the model that produced the returned message. A `fallback_message` entry in `usage.iterations` is the signal that a fallback model ran.

| Turn | `fallback` blocks | `usage.iterations` |
| ----- | ----- | ----- |
| The requested model answered | None | No `fallback_message` entry |
| A fallback model answered | One for each model that declined | A `message` entry for each model that declined, then `fallback_message` |
| Every model declined | One for each handover | The same, and `stop_reason` is `refusal` |
| Sticky routing served it | None | `fallback_message`, and no entry for the requested model |

An attempt that runs server tools has more than one entry.

```json
{
  "id": "msg_01XFDUDYJgAACzvnptvVoYEL",
  "type": "message",
  "role": "assistant",
  "model": "claude-opus-4-8",
  "content": [
    {
      "type": "fallback",
      "from": { "model": "claude-fable-5" },
      "to": { "model": "claude-opus-4-8" },
      "trigger": { "type": "refusal", "category": "cyber" }
    },
    {
      "type": "text",
      "text": "Start with bounds checks on every copy into a buffer."
    }
  ],
  "stop_reason": "end_turn",
  "stop_sequence": null,
  "stop_details": null,
  "usage": {
    "input_tokens": 412,
    "output_tokens": 264,
    "iterations": [
      {
        "type": "message",
        "model": "claude-fable-5",
        "input_tokens": 535,
        "output_tokens": 0,
        "cache_read_input_tokens": 0,
        "cache_creation_input_tokens": 0
      },
      {
        "type": "fallback_message",
        "model": "claude-opus-4-8",
        "input_tokens": 412,
        "output_tokens": 264,
        "cache_read_input_tokens": 0,
        "cache_creation_input_tokens": 0
      }
    ]
  }
}
```

## The `fallback` block

(See `beta_fallback_block` on `beta/messages` in [the API reference](https://platform.claude.com/docs/en/api/beta/messages#beta_fallback_block).)

## Non-streaming responses

The `fallback` blocks come first, then the fallback model’s content. After a refusal partway through, the response leaves out the first model’s output, and the fallback model starts without it. That output still shows in `usage.iterations` and is billed.

## Streaming responses

The retry continues on the same stream, and nothing that you already received is withdrawn.

| Refusal | `message_start` names | What follows |
| ----- | ----- | ----- |
| Before any output | The fallback model | The `fallback` block, then the answer. The first event waits for the fallback attempt to start |
| Partway through | The requested model | The open block closes, the `fallback` block arrives, and the fallback model continues |

* The `fallback` block is a `content_block_start` and a `content_block_stop`, with no deltas.
* The fallback model continues from the first model’s `text` blocks only. The other blocks stay in `content`, and it doesn’t read them. A request with a schema might get no fallback at this point. See [Structured outputs and strict tool use](https://platform.claude.com/docs/en/build-with-claude/refusals-and-fallback/server-side-fallback/responses#structured-outputs-and-strict-tool-use).
* After a refusal partway through, read the model from the last `fallback` block’s `to.model` or from the `fallback_message` entry in the final `message_delta`.
* `usage.service_tier`, `usage.inference_geo`, and `usage.speed` come from `message_start`, so they describe the attempt that opened the stream.

## Tool use

A fallback model can call tools, as the requested model can.

A refusal in a stream isn’t retried while a tool-use block is still open, for a client tool, a server tool, or an MCP tool. The refusal is returned, and the open block’s input can be cut off. It can still have a token for your own retry, as [When a refusal has a token](https://platform.claude.com/docs/en/build-with-claude/fallback-credit/redemption#when-a-refusal-has-a-token) says. A non-streaming request without a schema is retried at this point.

## Structured outputs and strict tool use

With [structured outputs](https://platform.claude.com/docs/en/build-with-claude/structured-outputs) or [strict tool use](https://platform.claude.com/docs/en/agents-and-tools/tool-use/strict-tool-use), you can receive a refusal with no further fallback attempt. This applies when the requested model or a fallback model is later than Claude 5.5.

These cases apply with or without streaming:

* The refusal comes after output that didn’t match your schema. If that output was a tool call, the refusal carries no [fallback credit](https://platform.claude.com/docs/en/build-with-claude/fallback-credit) token. If it was JSON output, redeeming the token can return a 400 error. If it does and no server tool ran, send the request without the token. If a server tool ran, return the error to your caller, because a retry runs and bills the tool again.
* The requested model accepts your schema, but the API can’t enforce it on the fallback model. For example, the schema has a [keyword that isn’t part of JSON Schema](https://platform.claude.com/docs/en/build-with-claude/structured-outputs/schema-rules#schema-keywords). Or the request is over that model’s schema limits, which are [stricter on Claude 5.5 and earlier models](https://platform.claude.com/docs/en/build-with-claude/structured-outputs/earlier-models#complexity-limits). The API doesn’t reject such a request up front.

These cases apply only on a stream:

* The refusal cuts off a strict tool call.
* The stream has already delivered text, and the request has a JSON output format.

If the request has a schema and the requested model is a [Claude 5.5 or earlier model](https://platform.claude.com/docs/en/build-with-claude/structured-outputs/earlier-models), these rules also apply:

* The request falls back to a model later than Claude 5.5 only if you list that model in `fallbacks`. That attempt follows that model’s rules, so in rare cases it stops with [`schema_enforcement_failed`](https://platform.claude.com/docs/en/build-with-claude/structured-outputs/troubleshooting#schema-enforcement-failed).
* With `fallbacks: "default"`, the API skips models later than Claude 5.5, so the refusal can stand.
* If you list a model later than Claude 5.5 and the request has a strict server tool other than code execution, the API returns a 400 error.

## When no fallback runs

In these cases, the response is the previous model’s refusal, and no later entry runs.

| Cause | `stop_details.recommended_model` |
| ----- | ----- |
| The fallback model is rate limited or overloaded | That model |
| A workspace rate limit of 0 blocks the fallback model | `null` |
| The refusal’s [category is excluded](https://platform.claude.com/docs/en/build-with-claude/refusals-and-fallback/reference/categories#handling-by-category) | `null` |
| Default routing has no model for the category | `null` |
| A tool-use block is open in a stream | `null` |
| A compaction summary was declined | `null` |

On a message thread, the API [might skip a fallback model](https://platform.claude.com/docs/en/build-with-claude/message-threads#fallbacks).

[Structured outputs and strict tool use](https://platform.claude.com/docs/en/build-with-claude/refusals-and-fallback/server-side-fallback/responses#structured-outputs-and-strict-tool-use) lists the cases for a request with a schema.

The fallback model’s 429 or 529 error isn’t returned. A server error after its attempt has started is returned, as on a direct request.

## Send the turn back

Send the assistant turn back with these changes. They matter only after a refusal partway through a stream, when blocks come before the last `fallback` block.

| Block | On the next turn |
| ----- | ----- |
| `fallback` | Keep it where it appeared |
| Any block after the last `fallback` block | Keep |
| `text` | Keep |
| `server_tool_use` before the last `fallback` block | Keep it with its result. Leave it out when it has no result |
| `tool_use` before the last `fallback` block | Leave it out and send no `tool_result` for it |
| `thinking`, `redacted_thinking`, or `connector_text` before the last `fallback` block | Leave it out |

* A `fallback` block is accepted only with a `server-side-fallback` beta, even on a request that doesn’t set `fallbacks`.
* The API uses the block’s position to validate the thinking around it. A request that sends thinking from both sides is rejected if the block is missing or moved.
* A `connector_text` block holds the text that some responses have between tool calls.

## Sticky routing

After a fallback model answers, later requests for that conversation that set `fallbacks` go straight to it. The requested model doesn’t run and isn’t billed.

* **Match:** The request must start with the same `system`, `tools`, and messages, and it must name the same model.
* **Entry:** The settings of that model’s entry in `fallbacks` apply.
* **Scope:** One workspace.
* **Duration:** About 1 hour from the latest request that it served.
* **Storage:** A hash of the conversation’s start and the model’s ID. The content isn’t stored. Nothing is recorded under zero data retention (ZDR) or with customer-managed encryption keys, so those requests have no sticky routing.
* **Threads:** A request that continues a message thread never starts or uses it.
* **Best effort:** The requested model can run again at any time, so your code has to handle both.
* **Streams:** The routing applies before the stream opens, so `message_start` names the fallback model.

## Rate limits

Each attempt that runs counts against its own model’s limits, including one that declined. A turn that sticky routing served counts only against the fallback model’s. An attempt that a rate limit blocks uses no tokens and counts as one request.

## More on server-side fallback

<CardGroup cols={2}>
  <Card title="Server-side fallback" icon="arrows-clockwise" href="https://platform.claude.com/docs/en/build-with-claude/refusals-and-fallback/server-side-fallback">
    Have the API retry a refused request on another model and return one response.
  </Card>

  <Card title="Server-side fallback pricing" icon="coins" href="https://platform.claude.com/docs/en/build-with-claude/refusals-and-fallback/server-side-fallback/pricing">
    How each attempt of a request is billed, and where the response reports it.
  </Card>

  <Card title="Server-side fallback troubleshooting" icon="tool" href="https://platform.claude.com/docs/en/build-with-claude/refusals-and-fallback/server-side-fallback/troubleshooting">
    Fixes for requests that didn’t fall back, responses from an unexpected model, and errors on the fallbacks field.
  </Card>
</CardGroup>

## More reference

<CardGroup cols={2}>
  <Card title="Server-side fallback requests" icon="file" href="https://platform.claude.com/docs/en/build-with-claude/refusals-and-fallback/server-side-fallback/requests">
    The rules for the fallbacks field, how each attempt’s settings resolve, and how it works with other features.
  </Card>
</CardGroup>

## Examples

<CardGroup cols={2}>
  <Card title="Streaming a response with server-side fallback" icon="lightning" href="https://platform.claude.com/docs/en/build-with-claude/refusals-and-fallback/examples/streaming-a-response-with-server-side-fallback">
    Show text as it streams, mark the point where another model takes over, and find the model that answered.
  </Card>
</CardGroup>
